---
name: audit-xls
description: Audit a spreadsheet for formula accuracy, errors, and common mistakes. Scopes to a selected range, a single sheet, or the entire model (including financial-model integrity checks like BS balance, cash tie-out, and logic sanity). Triggers on "audit this sheet", "check my formulas", "find formula errors", "QA this spreadsheet", "sanity check this", "debug model", "model check", "model won't balance", "something's off in my model", "model review".
---

# Audit Spreadsheet

Audit formulas and data for accuracy and mistakes. Scope determines depth — from quick formula checks on a selection up to full financial-model integrity audits.

## Step 1: Determine scope

If the user already gave a scope, use it. Otherwise **ask them**:

> What scope do you want me to audit?
> - **selection** — just the currently selected range
> - **sheet** — the current active sheet only
> - **model** — the whole workbook, including financial-model integrity checks (BS balance, cash tie-out, roll-forwards, logic sanity)

The **model** scope is the deepest — use it for DCF, LBO, 3-statement, merger, comps, or any integrated financial model before sending to a client or IC.

---

## Step 2: Formula-level checks (ALL scopes)

Run these regardless of scope:

| Check | What to look for |
|---|---|
| Formula errors | `#REF!`, `#VALUE!`, `#N/A`, `#DIV/0!`, `#NAME?` |
| Hardcodes inside formulas | `=A1*1.05` — the `1.05` should be a cell reference |
| Inconsistent formulas | A formula that breaks the pattern of its neighbors in a row/column |
| Off-by-one ranges | `SUM`/`AVERAGE` that misses the first or last row |
| Pasted-over formulas | Cell that looks like a formula but is actually a hardcoded value |
| Circular references | Intentional or accidental |
| Broken cross-sheet links | References to cells that moved or were deleted |
| Unit/scale mismatches | Thousands mixed with millions, % stored as whole numbers |
| Hidden rows/tabs | Could contain overrides or stale calculations |

---

## Step 3: Model-integrity checks (MODEL scope only)

If scope is **model**, identify the model type (DCF / LBO / 3-statement / merger / comps / custom) and run the appropriate integrity checks below.

### 3a. Structural review

| Check | What to look for |
|---|---|
| Input/formula separation | Are inputs clearly separated from calculations? |
| Color convention | Blue=input, black=formula, green=link — or whatever the model uses, applied consistently? |
| Tab flow | Logical order (Assumptions → IS → BS → CF → Valuation)? |
| Date headers | Consistent across all tabs? |
| Units | Consistent (thousands vs millions vs actuals)? |

### 3b. Balance Sheet

| Check | Test |
|---|---|
| BS balances | Total Assets = Total Liabilities + Equity (every period) |
| RE rollforward | Prior RE + Net Income − Dividends = Current RE |
| Goodwill/intangibles | Flow from acquisition assumptions (if M&A) |

If BS doesn't balance, **quantify the gap per period and trace where it breaks** — nothing else matters until this is fixed.

### 3c. Cash Flow Statement

| Check | Test |
|---|---|
| Cash tie-out | CF Ending Cash = BS Cash (every period) |
| CF sums | CFO + CFI + CFF = Δ Cash |
| D&A match | D&A on CF = D&A on IS |
| CapEx match | CapEx on CF matches PP&E rollforward on BS |
| WC changes | Signs match BS movements (ΔAR, ΔAP, ΔInventory) |

### 3d. Income Statement

| Check | Test |
|---|---|
| Revenue build | Ties to segment/product detail |
| Tax | Tax expense = Pre-tax income × tax rate (allow for deferred tax adj) |
| Share count | Ties to dilution schedule (options, converts, buybacks) |

### 3e. Circular references

- Interest → debt balance → cash → interest is a common intentional circ in LBO/3-stmt models
- If intentional: verify iteration toggle exists and works
- If unintentional: trace the loop and flag how to break it

### 3f. Logic & reasonableness

| Check | Flag if |
|---|---|
| Growth rates | >100% revenue growth without explanation |
| Margins | Outside industry norms |
| Terminal value dominance | TV > ~75% of DCF EV (yellow flag) |
| Hockey-stick | Projections ramp unrealistically in out-years |
| Compounding | EBITDA compounds to absurd $ by Year 10 |
| Edge cases | Model breaks at 0% or negative growth, negative EBITDA, leverage goes negative |

### 3g. Model-type-specific bugs

**DCF:**
- Discount rate applied to wrong period (mid-year vs end-of-year)
- Terminal value not discounted back
- WACC uses book values instead of market values
- FCF includes interest expense (should be unlevered)
- Tax shield double-counted

**LBO:**
- Debt paydown doesn't match cash sweep mechanics
- PIK interest not accruing to principal
- Management rollover not reflected in returns
- Exit multiple applied to wrong EBITDA (LTM vs NTM)
- Fees/expenses not deducted from Day 1 equity

**Merger:**
- Accretion/dilution uses wrong share count (pre- vs post-deal)
- Synergies not phased in
- Purchase price allocation doesn't balance
- Foregone interest on cash not included
- Transaction fees not in sources & uses

**3-statement:**
- Working capital changes have wrong sign
- Depreciation doesn't match PP&E schedule
- Debt maturity schedule doesn't match principal payments
- Dividends exceed net income without explanation

---

## Step 4: Report

Output a findings table:

| # | Sheet | Cell/Range | Severity | Category | Issue | Suggested Fix |
|---|---|---|---|---|---|---|

**Severity:**
- **Critical** — wrong output (BS doesn't balance, formula broken, cash doesn't tie)
- **Warning** — risky (hardcodes, inconsistent formulas, edge-case failures)
- **Info** — style/best-practice (color coding, layout, naming)

For **model** scope, prepend a summary line:

> Model type: [DCF/LBO/3-stmt/...] — Overall: [Clean / Minor Issues / Major Issues] — [N] critical, [N] warnings, [N] info

**Don't change anything without asking** — report first, fix on request.

---

## Notes

- **BS balance first** — if it doesn't balance, everything downstream is suspect
- **Hardcoded overrides are the #1 source of silent bugs** — search aggressively
- **Sign convention errors** (positive vs negative for cash outflows) are extremely common
- If the model uses VBA macros, note any macro-driven calculations that can't be audited from formulas alone
