# Report Structure and Templates

This document provides complete page-by-page templates and formatting requirements for the earnings update DOCX report.

## Complete Report Structure

**REPORT STRUCTURE:**

---

## PAGE 1: EARNINGS SUMMARY

**Top Section - Header:**
```
[COMPANY NAME] ([TICKER])
[QUARTER] [YEAR] EARNINGS UPDATE

[Current Date]

Rating: [MAINTAIN/RAISE/LOWER] [RATING]
Price (as of [date]): $XX.XX
Price Target: [OLD → NEW if changed, or MAINTAIN $XXX]
```

**Top Section - Quick Summary Box:**
```
EARNINGS SUMMARY
─────────────────────────────────────────────────
Q[X] [YEAR] RESULTS: [BEAT / INLINE / MISS]

                Reported    Est      Variance
Revenue         $X,XXX      $X,XXX   +$XXX (+X%)
EPS (Adj)       $X.XX       $X.XX    +$X.XX (+X%)

Key Takeaways:
■ [Takeaway 1 - one sentence]
■ [Takeaway 2 - one sentence]
■ [Takeaway 3 - one sentence]
```

**Main Content - Investment Impact (3-4 bullets):**

Use ■ character with **bold headers** and paragraph-length explanations:

```
■ **Results beat on strong [segment/geography/product], maintaining positive momentum**

Q[X] revenue of $X.XB exceeded our $X.XB estimate by X% and consensus by X%,
driven primarily by [specific driver]. [Segment] revenue grew X% YoY (vs. our
X% estimate), while [segment] grew X% (vs. X% estimate). Management highlighted
[specific products/initiatives] as key growth drivers and maintained confident
tone on outlook. The beat demonstrates [thesis point], reinforcing our positive
view.

■ **Margins expanded XXbps YoY despite [headwind], showcasing operational leverage**

[Detailed margin analysis paragraph...]

■ **Guidance raised / maintained / lowered - implies [interpretation]**

[Detailed guidance analysis paragraph...]

■ **Maintaining [RATING] with [raised/unchanged] $XXX price target**

[Investment conclusion paragraph...]
```

**Bottom Section - Updated Estimates Table:**

```
UPDATED FINANCIAL ESTIMATES
─────────────────────────────────────────────────────────────────
                     FY2024E (OLD)  FY2024E (NEW)  Change  FY2025E (NEW)
Revenue ($M)         XX,XXX         XX,XXX         +X%     XX,XXX
Revenue Growth (%)   X.X%           X.X%           +XXbps  X.X%
Gross Margin (%)     XX.X%          XX.X%          +XXbps  XX.X%
EBITDA ($M)          X,XXX          X,XXX          +X%     X,XXX
EBITDA Margin (%)    XX.X%          XX.X%          +XXbps  XX.X%
EPS (Adjusted) ($)   X.XX           X.XX           +X%     X.XX
P/E (x)              XX.Xx          XX.Xx          -X%     XX.Xx

Note: "E" = Estimate. Old estimates from [prior report date].
Source: Company data, [Firm Name] estimates.
```

---

## PAGES 2-3: DETAILED RESULTS ANALYSIS

Break down results by:

### Revenue Analysis (1 page)
- Total revenue beat/miss explanation
- Segment/geographic/product breakdown
- YoY and sequential trends
- Comparison to guidance (if provided)

**Table: Quarterly Revenue Progression**
```
                        Q[X-3]  Q[X-2]  Q[X-1]  Q[X]    YoY Chg  QoQ Chg
Total Revenue ($M)      X,XXX   X,XXX   X,XXX   X,XXX   +X%      +X%
  [Segment A] ($M)      XXX     XXX     XXX     XXX     +X%      +X%
  [Segment B] ($M)      XXX     XXX     XXX     XXX     +X%      +X%
  [Segment C] ($M)      XXX     XXX     XXX     XXX     +X%      +X%

Note: Q[X] = [Quarter] [Year]
Source: Company reports, [Firm Name] analysis
```

### Profitability Analysis (1 page)
- Gross margin analysis (drivers, trends)
- Operating margin analysis
- Below-the-line items (interest, tax, etc.)
- EPS reconciliation (adjusted vs. GAAP)

**Table: Margin Analysis**
```
                        Q[X-3]  Q[X-2]  Q[X-1]  Q[X]    YoY Chg
Gross Margin (%)        XX.X%   XX.X%   XX.X%   XX.X%   +XXbps
Operating Margin (%)    XX.X%   XX.X%   XX.X%   XX.X%   +XXbps
Net Margin (%)          XX.X%   XX.X%   XX.X%   XX.X%   +XXbps

Key Drivers:
+ [Positive driver 1]
+ [Positive driver 2]
- [Negative driver 1]
- [Negative driver 2]
```

**Embed 2-3 charts on these pages:**
- Chart 1: Quarterly revenue progression
- Chart 2: Quarterly EPS progression
- Chart 3: Margin trends

---

## PAGES 4-5: KEY METRICS & GUIDANCE

### Business Metrics (1 page)
- Customer count, ARPU, units, store count, etc.
- Whatever metrics company emphasizes
- Comparison to expectations
- Trends and outlook

**Table: Key Operating Metrics**
```
                        Q[X-3]  Q[X-2]  Q[X-1]  Q[X]    YoY Chg  Our Est  Var
[Metric 1]              XXX     XXX     XXX     XXX     +X%      XXX      +X%
[Metric 2]              XXX     XXX     XXX     XXX     +X%      XXX      +X%
[Metric 3]              XXX     XXX     XXX     XXX     +X%      XXX      +X%

Source: Company reports
```

### Guidance & Outlook (1 page)
- What guidance was provided (if any)
- Comparison to prior guidance
- Comparison to Street estimates
- Our assessment of achievability
- Key assumptions

**If guidance provided:**
```
MANAGEMENT GUIDANCE vs. ESTIMATES
─────────────────────────────────────────────────────────────────
                     New Guidance    Old Guidance    Change    Street
FY2024E Revenue      $XX-XXB         $XX-XXB         Raised    $XX.XB
FY2024E EPS          $X.XX-X.XX      $X.XX-X.XX      Raised    $X.XX

Our Take: [Brief assessment of guidance]
```

**Embed 2-3 charts:**
- Chart 4: Key metrics trends
- Chart 5: Guidance vs. Street comparison
- Chart 6: Revenue by segment/geography

---

## PAGES 6-7: UPDATED INVESTMENT THESIS

### Thesis Impact Assessment (1-2 pages)

For each key thesis pillar, assess impact of results:

```
■ **Thesis Pillar 1: [Original thesis statement]**

Status: [STRENGTHENED / UNCHANGED / WEAKENED]

Q[X] results [supported / challenged] this thesis pillar because [specific
evidence from results]. [Detailed analysis of 150-200 words explaining how
results impact this specific thesis element.]

■ **Thesis Pillar 2: [Original thesis statement]**

[Similar analysis]

■ **Thesis Pillar 3: [Original thesis statement]**

[Similar analysis]
```

### Risks Update (0.5 pages)
- Any new risks identified?
- Have existing risks been mitigated or worsened?
- Brief assessment

**Embed 1-2 charts:**
- Chart 7: Valuation vs. historical
- Chart 8: Estimate revision comparison

---

## PAGES 8-10: VALUATION & ESTIMATES

### Updated Valuation (1-2 pages)

**DCF Update:**
```
Updated DCF inputs based on Q[X] results:
- Revenue growth FY24E: X.X% → X.X% (raised/lowered)
- EBIT margin FY24E: XX.X% → XX.X%
- Terminal growth: X.X% (unchanged)
- WACC: X.X% (unchanged)

Updated DCF fair value: $XXX (prior: $XXX)
```

**Comparable Companies:**
```
[Company] trades at XX.Xx NTM P/E vs. peer median of XX.Xx (-X% discount).
Given [rationale], we believe [premium/discount/inline] valuation is warranted.
```

**Price Target Methodology:**
```
Our $XXX price target (prior: $XXX) is based on:
- XX% DCF
- XX% NTM P/E of XX.Xx (vs. peers at XX.Xx)
- XX% EV/EBITDA

Implied upside: +XX% from current price of $XXX
```

### Updated Estimates Detail

Provide updated estimates for at least current year and next year:

```
DETAILED ESTIMATE UPDATES
─────────────────────────────────────────────────────────────────
                            FY2024E                 FY2025E
                     Old      New      Change    New Estimate
Revenue ($B)         XX.X     XX.X     +X.X%     XX.X
  [Segment A]        XX.X     XX.X     +X.X%     XX.X
  [Segment B]        XX.X     XX.X     +X.X%     XX.X

Gross Profit ($B)    XX.X     XX.X     +X.X%     XX.X
Gross Margin (%)     XX.X%    XX.X%    +XXbps    XX.X%

EBITDA ($B)          X.X      X.X      +X.X%     X.X
EBITDA Margin (%)    XX.X%    XX.X%    +XXbps    XX.X%

Operating Income     X.X      X.X      +X.X%     X.X
Op Margin (%)        XX.X%    XX.X%    +XXbps    XX.X%

Net Income ($B)      X.X      X.X      +X.X%     X.X
EPS - Adjusted ($)   X.XX     X.XX     +X.X%     X.XX
EPS - GAAP ($)       X.XX     X.XX     +X.X%     X.XX

P/E (x)              XX.Xx    XX.Xx              XX.Xx
EV/EBITDA (x)        XX.Xx    XX.Xx              XX.Xx

Source: [Firm Name] estimates
```

**Embed 1-2 charts:**
- Chart 9: P/E or EV/EBITDA bands
- Chart 10: Price target walk (old → new)

---

## PAGES 11-12: APPENDIX (Optional)

### Detailed Quarterly Models (if space allows)
- Income statement detail
- Cash flow highlights
- Balance sheet highlights

### Call Transcript Highlights (optional)
- Key Q&A excerpts
- Notable management quotes

### Peer Comparison (if peers have reported)
- How results compare to competitors
- Market share implications

**Embed final charts:**
- Chart 11: Peer comparison
- Chart 12: Additional supporting charts

---

## FORMATTING REQUIREMENTS

### 1. Page 1 Requirements
- Clear rating (MAINTAIN OUTPERFORM, RAISE TO BUY, etc.)
- Updated price target prominently displayed
- Summary table with old/new estimates
- 3-4 paragraph-length bullets with ■ character

### 2. All Tables Requirements
- Source line at bottom
- Clear column headers
- Shading for header rows

### 3. All Charts Requirements
- "Figure X - [Title]" caption above
- "Source: [Source]" line below
- Professional styling

### 4. Year Notation
- Use A for actual (Q3'24A)
- Use E for estimate (Q4'24E)

### 5. Writing Style
- Lead with numbers ("Revenue grew 15% to $1.2B" not "Strong revenue growth")
- Use "vs." not "versus"
- Be direct and concise
- Focus on what's NEW

### 6. Hyperlink Requirements ⭐⭐⭐
- ALL URLs must be clickable hyperlinks in Word
- Blue, underlined text that opens on Ctrl+Click
- Display text meaningful (not raw URL)
- Every source citation should have clickable link where applicable
- No plain text URLs - always format as hyperlinks

## Citation Examples for Specific Content

### For Beat/Miss Analysis:
```
Revenue of $2.45B beat consensus of $2.39B by $60M (2.5%)¹

¹ Bloomberg consensus as of market close November 6, 2024; Company earnings release November 7, 2024
  [Hyperlink "earnings release" to: https://investor.company.com/news/q3-2024-earnings]
```

### For Guidance:
```
Management raised FY2024 revenue guidance to $9.8-10.0B from prior $9.5-9.7B²

² Q3 2024 Earnings Call, November 7, 2024, CFO prepared remarks
  [Hyperlink "Earnings Call" to: https://seekingalpha.com/article/...]
  Prior guidance from Q2 earnings call August 8, 2024
  [Hyperlink "Q2 earnings call" to August transcript]
```

### For Key Metrics:
```
Enterprise customers grew 23% YoY to 845, with net revenue retention at 128%³

³ Q3 2024 10-Q, page 23
  [Hyperlink "10-Q" to: https://www.sec.gov/cgi-bin/viewer?accession=...]
  Q3 2024 Investor Presentation slide 8
  [Hyperlink "Investor Presentation" to PDF]
```
