---
name: earnings-preview
description: Build pre-earnings analysis with estimate models, scenario frameworks, and key metrics to watch. Use before a company reports quarterly earnings to prepare positioning notes, set up bull/bear scenarios, and identify what will move the stock. Triggers on "earnings preview", "what to watch for [company] earnings", "pre-earnings", "earnings setup", or "preview Q[X] for [company]".
---

# Earnings Preview

## Workflow

### Step 1: Gather Context

- Identify the company and reporting quarter
- Pull consensus estimates via web search (revenue, EPS, key segment metrics)
- Find the earnings date and time (pre-market vs. after-hours)
- Review the company's prior quarter earnings call for any guidance or commentary

### Step 2: Key Metrics Framework

Build a "what to watch" framework specific to the company:

**Financial Metrics:**
- Revenue vs. consensus (total and by segment)
- EPS vs. consensus
- Margins (gross, operating, net) — expanding or contracting?
- Free cash flow
- Forward guidance vs. consensus

**Operational Metrics** (sector-specific):
- Tech/SaaS: ARR, net retention, RPO, customer count
- Retail: Same-store sales, traffic, basket size
- Industrials: Backlog, book-to-bill, price vs. volume
- Financials: NIM, credit quality, loan growth, fee income
- Healthcare: Scripts, patient volumes, pipeline updates

### Step 3: Scenario Analysis

Build 3 scenarios with stock price implications:

| Scenario | Revenue | EPS | Key Driver | Stock Reaction |
|----------|---------|-----|------------|----------------|
| Bull | | | | |
| Base | | | | |
| Bear | | | | |

For each scenario:
- What would need to happen operationally
- What management commentary would signal this
- Historical context — how has the stock moved on similar prints?

### Step 4: Catalyst Checklist

Identify the 3-5 things that will determine the stock's reaction:

1. [Metric] vs. [consensus/whisper number] — why it matters
2. [Guidance item] — what the buy-side expects to hear
3. [Narrative shift] — any strategic changes, M&A, restructuring

### Step 5: Output

One-page earnings preview with:
- Company, quarter, earnings date
- Consensus estimates table
- Key metrics to watch (ranked by importance)
- Bull/base/bear scenario table
- Catalyst checklist
- Trading setup: recent stock performance, implied move from options

## Important Notes

- Consensus estimates change — always note the source and date of estimates
- "Whisper numbers" from buy-side surveys are often more relevant than published consensus
- Historical earnings reactions help calibrate expectations (search for "[company] earnings reaction history")
- Options-implied move tells you what the market expects — compare to your scenarios
