---
name: model-update
description: Update financial models with new data — quarterly earnings, management guidance, macro changes, or revised assumptions. Adjusts estimates, recalculates valuation, and flags material changes. Use after earnings, guidance updates, or when assumptions need refreshing. Triggers on "update model", "plug earnings", "refresh estimates", "update numbers for [company]", "new guidance", or "revise estimates".
---

# Model Update

## Workflow

### Step 1: Identify What Changed

Determine the update trigger:
- **Earnings release**: New quarterly actuals to plug in
- **Guidance change**: Company updated forward outlook
- **Estimate revision**: Analyst changing assumptions based on new data
- **Macro update**: Interest rates, FX, commodity prices changed
- **Event-driven**: M&A, restructuring, new product, management change

### Step 2: Plug New Data

#### After Earnings
Update the model with reported actuals:

| Line Item | Prior Estimate | Actual | Delta | Notes |
|-----------|---------------|--------|-------|-------|
| Revenue | | | | |
| Gross Margin | | | | |
| Operating Expenses | | | | |
| EBITDA | | | | |
| EPS | | | | |
| [Key metric 1] | | | | |
| [Key metric 2] | | | | |

**Segment Detail** (if applicable):
- Update each segment's revenue and margin
- Note any segment mix shifts

**Balance Sheet / Cash Flow Updates**:
- Cash and debt balances
- Share count (buybacks, dilution)
- Capex actual vs. estimate
- Working capital changes

### Step 3: Revise Forward Estimates

Based on the new data, adjust forward estimates:

| | Old FY Est | New FY Est | Change | Old Next FY | New Next FY | Change |
|---|-----------|-----------|--------|------------|------------|--------|
| Revenue | | | | | | |
| EBITDA | | | | | | |
| EPS | | | | | | |

**Key Assumption Changes:**
- What assumptions are you changing and why?
- Revenue growth rate: old → new (reason)
- Margin assumption: old → new (reason)
- Any new items (restructuring charges, one-time gains, etc.)

### Step 4: Valuation Impact

Recalculate valuation with updated estimates:

| Valuation Method | Prior | Updated | Change |
|-----------------|-------|---------|--------|
| DCF fair value | | | |
| P/E (NTM EPS × target multiple) | | | |
| EV/EBITDA (NTM EBITDA × target multiple) | | | |
| **Price Target** | | | |

### Step 5: Summary & Action

**Estimate Change Summary:**
- One paragraph: what changed, why, and what it means for the stock
- Is this a thesis-changing event or noise?

**Rating / Price Target:**
- Maintain or change rating?
- New price target (if changed) with methodology
- Upside/downside to current price

### Step 6: Output

- Updated Excel model (if user provides the existing model)
- Estimate change summary (markdown or Word)
- Updated price target derivation

## Important Notes

- Always reconcile your estimates to the company's reported figures before projecting forward
- Note any non-recurring items and whether your estimates are GAAP or adjusted
- Track your estimate revision history — it shows your analytical progression
- If the quarter was noisy, separate signal from noise in your estimate changes
- Check consensus after updating — how do your revised estimates compare to the Street?
- Share count matters — dilution from stock comp, converts, or buybacks can materially affect EPS
