---
name: morning-note
description: Draft concise morning meeting notes summarizing overnight developments, trade ideas, and key events for coverage stocks. Designed for the 7am morning meeting format — tight, opinionated, actionable. Triggers on "morning note", "morning meeting", "what happened overnight", "trade idea", "morning call prep", or "daily note".
---

# Morning Note

## Workflow

### Step 1: Overnight Developments

Scan for relevant events across coverage universe:

**Earnings & Guidance**
- Any coverage companies reporting overnight or pre-market?
- Earnings surprises (beat/miss on revenue, EPS, key metrics)
- Guidance changes (raised, lowered, maintained)

**News & Events**
- M&A announcements or rumors
- Management changes
- Product launches or regulatory decisions
- Analyst upgrades/downgrades from competitors
- Macro data or policy changes affecting the sector

**Market Context**
- Overnight futures / pre-market moves
- Sector ETF performance
- Relevant commodity or currency moves
- Key economic data releases today

### Step 2: Morning Note Format

Keep it tight — a morning note should be readable in 2 minutes:

---

**[Date] Morning Note — [Analyst Name]**
**[Sector Coverage]**

**Top Call: [Headline — the one thing PMs need to hear]**
- 2-3 sentences on the key development and why it matters
- Stock impact: price target, rating reiteration/change

**Overnight/Pre-Market Developments**
- [Company A]: One-line summary of earnings/news + our take
- [Company B]: One-line summary + our take
- [Sector/Macro]: Relevant sector-wide development

**Key Events Today**
- [Time]: [Company] earnings call
- [Time]: Economic data release (expectations vs. our view)
- [Time]: Conference or investor day

**Trade Ideas** (if any)
- [Long/Short] [Company]: 1-2 sentence thesis + catalyst
- Risk: What would make this wrong

---

### Step 3: Quick Takes on Earnings

If a coverage company reported, provide a quick reaction:

| Metric | Consensus | Actual | Beat/Miss |
|--------|-----------|--------|-----------|
| Revenue | | | |
| EPS | | | |
| [Key metric] | | | |
| Guidance | | | |

**Our Take**: 2-3 sentences — is this good or bad for the stock? Does it change our thesis?

**Action**: Maintain / Upgrade / Downgrade rating? Adjust price target?

### Step 4: Output

- Markdown text for email/Slack distribution
- Word document if formal distribution is needed
- Keep to 1 page max — PMs and traders won't read more

## Important Notes

- Be opinionated — morning notes that just summarize news without a view are useless
- Lead with the most important thing — don't bury the headline
- "No news" is a valid morning note — say "nothing material overnight, maintaining positioning"
- Distinguish between actionable events (earnings, M&A) and noise (minor analyst notes, non-events)
- Time-stamp your takes — if you're writing at 6am, note that pre-market may change by open
- If you're wrong, own it in the next morning note — credibility matters more than being right every time
