# Frameworks Reference

## 2x2 Matrix: Common Axis Pairs by Industry

*Technology/SaaS:* Product breadth × Customer segment, Integration depth × Geographic reach

*Consumer/Retail:* Price point × Product range, Online × Offline presence

*Financial Services:* Product complexity × Customer sophistication, Scale × Specialization

*Healthcare:* Care setting × Payer mix, Technology enablement × Service breadth

*Industrial:* Customization × Scale, Geographic scope × Vertical focus
