# Schemas Reference

Additional table formats not shown in main SKILL.md.

## M&A Transaction Table

| Acquirer | Target | Date | Deal Value | Multiple | Rationale |
|----------|--------|------|------------|----------|-----------|
| Company A | Company B | MMM YYYY | $X.XB | X.Xx EV/Rev | [Strategic logic] |

State multiple methodology: "X.Xx EV/Revenue" or "X.Xx EV/EBITDA"

## Scenario Analysis Table

| Scenario | Probability | Valuation | Key Assumptions |
|----------|-------------|-----------|-----------------|
| Bull | XX% | $XXB | [Specific, quantified] |
| Base | XX% | $XXB | [Specific, quantified] |
| Bear | XX% | $XXB | [Specific, quantified] |

## Slide Structure

```
┌─────────────────────────────────────────────────────────────┐
│ [Insight headline, not topic]                               │
├─────────────────────────────────────────────────────────────┤
│                                                             │
│                     [Main Content]                          │
│                                                             │
├─────────────────────────────────────────────────────────────┤
│ Source: [Citation] ([Date])                                 │
└─────────────────────────────────────────────────────────────┘
```
