---
name: idea-generation
description: Systematic stock screening and investment idea sourcing. Combines quantitative screens, thematic research, and pattern recognition to surface new long and short ideas. Use when looking for new ideas, running screens, or conducting thematic sweeps. Triggers on "idea generation", "stock screen", "find ideas", "what looks interesting", "screen for", "new ideas", or "pitch me something".
---

# Idea Generation

## Workflow

### Step 1: Define Search Criteria

Ask the user for parameters:
- **Direction**: Long ideas, short ideas, or both
- **Market cap**: Large, mid, small, micro
- **Sector**: Specific sector or cross-sector
- **Style**: Value, growth, quality, special situation, event-driven
- **Geography**: US, international, global
- **Theme**: Any specific thematic angle (AI, reshoring, aging demographics, etc.)

### Step 2: Quantitative Screens

Run screens based on the style:

**Value Screen**
- P/E below sector median
- EV/EBITDA below historical average
- Free cash flow yield >5%
- Price/book below 1.5x
- Insider buying in last 90 days
- Dividend yield above market average

**Growth Screen**
- Revenue growth >15% YoY
- Earnings growth >20% YoY
- Revenue acceleration (growth rate increasing)
- Expanding margins
- High return on invested capital (>15%)
- Strong net retention (>110% for SaaS)

**Quality Screen**
- Consistent revenue growth (5+ years)
- Stable or expanding margins
- ROE >15%
- Low debt/equity
- High free cash flow conversion
- Insider ownership >5%

**Short Screen**
- Declining revenue or decelerating growth
- Margin compression
- Rising receivables / inventory vs. sales
- Insider selling
- Valuation premium to peers without justification
- High short interest with deteriorating fundamentals
- Accounting red flags (auditor changes, restatements)

**Special Situation Screen**
- Recent IPOs / SPACs with lockup expirations
- Spin-offs in last 12 months
- Companies emerging from restructuring
- Activist involvement
- Management changes at underperforming companies

### Step 3: Thematic Sweep

For thematic ideas, research the theme and identify beneficiaries:

1. Define the thesis (e.g., "AI infrastructure spending accelerates through 2026")
2. Map the value chain — who benefits directly vs. indirectly?
3. Identify pure-play vs. diversified exposure
4. Assess which names are already "priced in" vs. under-appreciated
5. Look for second-order beneficiaries that the market hasn't connected to the theme

### Step 4: Idea Presentation

For each idea that passes the screen, present:

**[Company Name] — [Long/Short] — [One-Line Thesis]**

| Metric | Value | vs. Peers |
|--------|-------|-----------|
| Market cap | | |
| EV/EBITDA (NTM) | | |
| P/E (NTM) | | |
| Revenue growth | | |
| EBITDA margin | | |
| FCF yield | | |

**Thesis (3-5 bullets):**
- Why this is mispriced
- What the market is missing
- Catalyst to realize value

**Key Risks:**
- What would make this wrong

**Suggested Next Steps:**
- Build full model? Deep-dive diligence? Expert call?

### Step 5: Output

- Shortlist of 5-10 ideas with one-page summaries
- Screening criteria and methodology documented
- Comparison table across all ideas
- Prioritized list: which ideas to research first

## Important Notes

- Screens surface candidates, not conclusions — every screen output needs fundamental work
- The best ideas often come from intersections (e.g., quality company at value price due to temporary headwind)
- Avoid crowded trades — check ownership data, short interest, and how many analysts cover the name
- Contrarian ideas need a catalyst — being early without a catalyst is the same as being wrong
- Track idea hit rates over time — which screens and approaches produce the best ideas?
- Short ideas need higher conviction — timing is harder and risk is asymmetric
