---
name: sector-overview
description: Create comprehensive industry and sector landscape reports covering market dynamics, competitive positioning, key players, and thematic trends. Use for client requests, sector initiations, thematic research pieces, or internal knowledge building. Triggers on "sector overview", "industry report", "market landscape", "sector analysis", "industry deep dive", or "thematic research".
---

# Sector Overview

## Workflow

### Step 1: Define Scope

- **Sector / subsector**: What industry and how narrowly defined?
- **Purpose**: Client report, internal research, pitch material, idea generation
- **Depth**: High-level overview (5-10 pages) or deep dive (20-30 pages)
- **Angle**: Neutral landscape vs. thematic thesis (e.g., "AI infrastructure buildout")
- **Universe**: Public companies only, or include private?

### Step 2: Market Overview

**Market Size & Growth**
- Total addressable market (TAM) with source
- Historical growth rate (5-year CAGR)
- Forecast growth rate and key assumptions
- Market segmentation (by product, geography, end market, customer type)

**Industry Structure**
- Fragmented vs. consolidated — top 5 market share
- Value chain map — where does value accrue?
- Business model types (subscription, transaction, licensing, services)
- Barriers to entry (capital, regulatory, technical, network effects)

**Key Trends & Drivers**
- Secular tailwinds (3-5 major trends)
- Headwinds and risks
- Technology disruption vectors
- Regulatory developments
- M&A activity and consolidation trends

### Step 3: Competitive Landscape

**Company Profiles** (for top 5-10 players):

| Company | Revenue | Growth | EBITDA Margin | Market Share | Key Differentiator |
|---------|---------|--------|--------------|-------------|-------------------|
| | | | | | |

For each company, brief profile:
- Business description (2-3 sentences)
- Strategic positioning and moat
- Recent developments (earnings, M&A, product launches)
- Valuation snapshot (P/E, EV/EBITDA, EV/Revenue)

**Competitive Dynamics**
- How do companies compete? (price, product, service, distribution)
- Who is gaining/losing share and why?
- Disruption risk from new entrants or adjacent players

### Step 4: Valuation Context

- Sector trading multiples (current and historical range)
- Premium/discount drivers (growth, margins, market position)
- Recent M&A transaction multiples
- How does the sector compare to the broader market?

### Step 5: Investment Implications

- Where are the best risk/reward opportunities?
- What thematic bets can be expressed through this sector?
- Key debates in the sector (bull vs. bear arguments)
- Catalysts that could change the sector narrative

### Step 6: Output

- Word document or PowerPoint with:
  - Market overview and sizing
  - Competitive landscape map
  - Company comparison table
  - Valuation summary
  - Key charts: market growth, share trends, valuation history
- Excel appendix with detailed company data

## Important Notes

- Source all market size data — cite the research firm or methodology
- Distinguish between TAM hype and realistic addressable market
- Sector overviews age fast — note the date and flag data that may be stale
- Charts are essential — market size waterfall, competitive positioning matrix, valuation scatter plot
- If for a client, tailor the "so what" to their specific situation (M&A target identification, competitive positioning, market entry)
