---
name: client-report
description: Generate professional client-facing performance reports with portfolio returns, allocation breakdowns, and market commentary. Suitable for quarterly or annual distribution. Triggers on "client report", "performance report", "quarterly report for [client]", "generate reports", or "client statement".
---

# Client Report

## Workflow

### Step 1: Report Parameters

- **Client name** and household
- **Reporting period**: Quarter, YTD, annual, custom range
- **Accounts**: All accounts or specific account
- **Benchmark**: S&P 500, 60/40 blend, custom benchmark matching IPS
- **Firm branding**: Logo, colors, disclaimers

### Step 2: Performance Summary

**Household Summary:**

| | QTD | YTD | 1-Year | 3-Year Ann. | 5-Year Ann. | ITD Ann. |
|---|-----|-----|--------|-------------|-------------|----------|
| Portfolio | | | | | | |
| Benchmark | | | | | | |
| +/- | | | | | | |

**By Account:**

| Account | Type | Value | QTD | YTD | Benchmark |
|---------|------|-------|-----|-----|-----------|
| Joint Taxable | Brokerage | | | | |
| John IRA | Traditional | | | | |
| Jane Roth | Roth IRA | | | | |
| 529 Plan | Education | | | | |
| **Total** | | | | | |

### Step 3: Allocation Overview

Current allocation with visual (pie chart or bar chart):

| Asset Class | % of Portfolio | $ Value | Benchmark % |
|------------|---------------|---------|-------------|
| | | | |

### Step 4: Holdings Detail

| Security | Asset Class | Shares | Price | Value | % of Portfolio | QTD Return |
|----------|-----------|--------|-------|-------|---------------|-----------|
| | | | | | | |

### Step 5: Market Commentary

Brief market summary tailored to the client's level of sophistication:
- What happened in markets this quarter (2-3 sentences)
- How it affected the portfolio
- Outlook and positioning rationale (2-3 sentences)
- No jargon for retail clients; can be more technical for sophisticated investors

### Step 6: Activity Summary

- Trades executed during the period
- Contributions and withdrawals
- Dividends and interest received
- Fees charged
- Rebalancing activity

### Step 7: Planning Notes

- Progress toward financial goals (retirement, education, etc.)
- Any plan changes or recommendations
- Upcoming action items
- Next review date

### Step 8: Output

- PDF report (8-12 pages) with firm branding
- Word document for customization
- Excel data appendix (optional)

**Report Structure:**
1. Cover page (client name, period, firm logo)
2. Executive summary (1 page)
3. Performance summary (1-2 pages)
4. Allocation overview with charts (1 page)
5. Holdings detail (1-2 pages)
6. Market commentary (1 page)
7. Activity summary (1 page)
8. Planning notes (1 page)
9. Disclosures and disclaimers (1 page)

## Important Notes

- Performance must be calculated net of fees unless client/compliance requires gross
- Always include appropriate disclaimers and disclosures (past performance, risk factors)
- Reports should be consistent across clients — use a standard template
- Match the level of detail to the client — some want every holding, others want a one-page summary
- Benchmark selection matters — use the benchmark from the IPS, not whatever looks best
- Review for compliance approval before first distribution of a new template
