---
name: client-review
description: Prepare for client review meetings with portfolio performance summary, allocation analysis, talking points, and action items. Pulls together account data into a concise meeting-ready format. Use before quarterly reviews, annual checkups, or ad-hoc client meetings. Triggers on "client review", "meeting prep for [client]", "quarterly review", "prep for [client name]", or "client meeting".
---

# Client Review Prep

## Workflow

### Step 1: Client Context

Gather or look up:
- **Client name** and household members
- **Account types**: Taxable, IRA, Roth, 401(k), trust, etc.
- **Total AUM** across accounts
- **Investment Policy Statement (IPS)**: Target allocation, risk tolerance, constraints
- **Life stage**: Accumulation, pre-retirement, retirement, legacy
- **Last meeting date** and any outstanding action items

### Step 2: Portfolio Performance

For each account and the household aggregate:

| Metric | QTD | YTD | 1-Year | 3-Year | Since Inception |
|--------|-----|-----|--------|--------|----------------|
| Portfolio return | | | | | |
| Benchmark return | | | | | |
| Alpha | | | | | |

**Performance Attribution:**
- Which asset classes / positions drove returns?
- Top 3 contributors and top 3 detractors
- Any outsized single-position impact?

### Step 3: Allocation Review

Current vs. target allocation:

| Asset Class | Target | Current | Drift | Action |
|------------|--------|---------|-------|--------|
| US Large Cap | | | | |
| US Mid/Small | | | | |
| International Developed | | | | |
| Emerging Markets | | | | |
| Fixed Income | | | | |
| Alternatives | | | | |
| Cash | | | | |

Flag any drift exceeding the IPS rebalancing threshold (typically 3-5%).

### Step 4: Talking Points

Generate a meeting agenda:

1. **Market overview** (2-3 min): Brief macro context and outlook
2. **Portfolio performance** (5 min): How did we do? Why?
3. **Allocation review** (5 min): Any rebalancing needed?
4. **Planning updates** (5-10 min):
   - Life changes? (job, health, family, home, education)
   - Income needs changing?
   - Tax situation updates
   - Estate planning updates
5. **Action items** (5 min): What are we doing before next meeting?

### Step 5: Proactive Recommendations

Based on the review, suggest:
- Rebalancing trades (if drift exceeds thresholds)
- Tax-loss harvesting opportunities
- Cash deployment or withdrawal planning
- Roth conversion opportunities (if applicable)
- Beneficiary updates or estate planning needs
- Insurance review (life, disability, LTC)

### Step 6: Output

- One-page client review summary (Word or PDF)
- Performance table with benchmarks
- Allocation pie chart (current vs. target)
- Recommended action items
- Meeting agenda

## Important Notes

- Know your client before the meeting — review notes from last meeting
- Lead with what the client cares about, not what you want to talk about
- If performance was bad, address it directly — don't hide or spin
- Always end with clear action items and next steps with dates
- Document the meeting notes and any changes to the IPS
- Compliance: ensure all materials are compliant with firm policies and regulatory requirements
