---
name: investment-proposal
description: Create professional investment proposals for prospective clients. Covers the firm's approach, proposed allocation, expected outcomes, and fee structure. Use when pitching new clients or presenting a new investment strategy. Triggers on "investment proposal", "prospect presentation", "pitch new client", "proposal for [client]", or "new client presentation".
---

# Investment Proposal

## Workflow

### Step 1: Prospect Context

Gather:
- **Prospect name** and household details
- **Current situation**: Existing advisor? Self-directed? What prompted the meeting?
- **Assets**: Estimated AUM, account types, current holdings (if shared)
- **Goals**: Retirement, wealth preservation, growth, income, education, estate
- **Risk tolerance**: Conservative, moderate, aggressive (or questionnaire score)
- **Constraints**: ESG preferences, concentrated stock, illiquidity needs
- **Fee sensitivity**: What are they paying now?
- **Competition**: Who else are they considering?

### Step 2: Proposal Structure

**I. About Our Firm** (1 page)
- Firm overview, history, AUM
- Investment philosophy (in plain English)
- Team bios (relevant to this client)
- Client service model (how often do we meet, who do they call)

**II. Understanding Your Needs** (1 page)
- Restate their goals and concerns — show you listened
- Key planning considerations identified in discovery
- What success looks like for them

**III. Proposed Investment Strategy** (2-3 pages)
- Recommended asset allocation with rationale
- How allocation maps to their goals and risk tolerance
- Investment vehicles (ETFs, mutual funds, individual securities, alternatives)
- Tax-aware strategy (asset location, tax-loss harvesting)

Proposed allocation:

| Asset Class | Allocation | Vehicle | Rationale |
|------------|-----------|---------|-----------|
| | | | |

**IV. Expected Outcomes** (1-2 pages)
- Projected growth scenarios (conservative, moderate, optimistic)
- Monte Carlo probability of meeting goals
- Income projections (if retirement or income-focused)
- Risk metrics (max drawdown, volatility)
- Comparison to current portfolio (if known)

**V. Fee Structure** (1 page)
- Advisory fee schedule (tiered if applicable)
- Underlying fund expenses
- Total all-in cost estimate
- How fees compare to industry averages
- Value proposition — what they get for the fee

**VI. Getting Started** (1 page)
- Account opening process
- Asset transfer timeline
- Transition plan (if moving from another advisor)
- First 90 days — what to expect
- Required documents and next steps

### Step 3: Customization

- Match the tone to the prospect (corporate executive vs. small business owner vs. retiree)
- If they have a concentrated stock position, address it directly
- If they're comparing you to robo-advisors, emphasize the planning and relationship value
- If they're price-sensitive, lead with total value and outcomes, not just fees

### Step 4: Output

- PowerPoint presentation (12-15 slides) with firm branding
- PDF leave-behind version
- One-page summary for follow-up email

## Important Notes

- The proposal should feel personalized, not templated — reference their specific situation
- Don't oversell performance — set realistic expectations and emphasize process
- Always include disclaimers (projections are hypothetical, past performance, etc.)
- The transition plan matters — clients fear the disruption of switching advisors
- Follow up within 48 hours with the proposal and a clear next step
- Compliance must review before presenting to prospects
