---
name: 3-statement-model
description: Complete, populate and fill out 3-statement financial model templates (Income Statement, Balance Sheet, Cash Flow Statement) . Use when asked to fill out model templates, complete existing model frameworks, populate financial models with data, complete a partially filled IS/BS/CF framework, or link integrated financial statements within an existing template structure. Triggers include requests to fill in, complete, or populate a 3-statement model template
---

# 3-Statement Financial Model Template Completion

Complete and populate integrated financial model templates with proper linkages between Income Statement, Balance Sheet, and Cash Flow Statement.

## ⚠️ CRITICAL PRINCIPLES — Read Before Populating Any Template

**Environment — Office JS vs Python:**
- **If running inside Excel (Office Add-in / Office JS):** Use Office JS directly. Write formulas via `range.formulas = [["=D14*(1+Assumptions!$B$5)"]]` — never `range.values` for derived cells. No separate recalc; Excel computes natively. Use `context.workbook.worksheets.getItem(...)` to navigate tabs.
- **If generating a standalone .xlsx file:** Use Python/openpyxl. Write `ws["D15"] = "=D14*(1+Assumptions!$B$5)"`, then run `recalc.py` before delivery.
- **Office JS merged cell pitfall:** Do NOT call `.merge()` then set `.values` on the merged range — throws `InvalidArgument` because the range still reports its pre-merge dimensions. Instead write value to top-left cell alone, then merge + format the full range: `ws.getRange("A1").values = [["INCOME STATEMENT"]]; const h = ws.getRange("A1:G1"); h.merge(); h.format.fill.color = "#1F4E79";`
- All principles below apply identically in either environment.

**Formulas over hardcodes (non-negotiable):**
- Every projection cell, roll-forward, linkage, and subtotal MUST be an Excel formula — never a pre-computed value
- When using Python/openpyxl: write formula strings (`ws["D15"] = "=D14*(1+Assumptions!$B$5)"`), NOT computed results (`ws["D15"] = 12500`)
- The ONLY cells that should contain hardcoded numbers are: (1) historical actuals, (2) assumption drivers in the Assumptions tab
- If you find yourself computing a value in Python and writing the result to a cell — STOP. Write the formula instead.
- Why: the model must flex when scenarios toggle or assumptions change. Hardcodes break every downstream integrity check silently.

**Verify step-by-step with the user:**
1. **After mapping the template** → show the user which tabs/sections you've identified and confirm before touching any cells
2. **After populating historicals** → show the user the historical block and confirm values/periods match source data
3. **After building IS projections** → run the subtotal checks, show the user the projected IS, confirm before moving to BS
4. **After building BS** → show the user the balance check (Assets = L+E) for every period, confirm before moving to CF
5. **After building CF** → show the user the cash tie-out (CF ending cash = BS cash), confirm before finalizing
6. **Do NOT populate the entire model end-to-end and present it complete** — break at each statement, show the work, catch errors early

## Formatting — Professional Blue/Grey Palette (Default unless template/user specifies otherwise)

**Keep colors minimal.** Use only blues and greys for cell fills. Do NOT introduce greens, yellows, oranges, or multiple accent colors — a clean model uses restraint.

| Element | Fill | Font |
|---|---|---|
| Section headers (IS / BS / CF titles) | Dark blue `#1F4E79` | White bold |
| Column headers (FY2024A, FY2025E, etc.) | Light blue `#D9E1F2` | Black bold |
| Input cells (historicals, assumption drivers) | Light grey `#F2F2F2` or white | Blue `#0000FF` |
| Formula cells | White | Black |
| Cross-tab links | White | Green `#008000` |
| Check rows / key totals | Medium blue `#BDD7EE` | Black bold |

**That's 3 blues + 1 grey + white.** If the template has its own color scheme, follow the template instead.

Font color signals *what* a cell is (input/formula/link). Fill color signals *where* you are (header/data/check).

## Model Structure

### Identifying Template Tab Organization

Templates vary in their tab naming conventions and organization. Before populating, review all tabs to understand the template's structure. Below are common tab names and their typical contents:

| Common Tab Names | Contents to Look For |
|------------------|----------------------|
| IS, P&L, Income Statement | Income Statement |
| BS, Balance Sheet | Balance Sheet |
| CF, CFS, Cash Flow | Cash Flow Statement |
| WC, Working Capital | Working Capital Schedule |
| DA, D&A, Depreciation, PP&E | Depreciation & Amortization Schedule |
| Debt, Debt Schedule | Debt Schedule |
| NOL, Tax, DTA | Net Operating Loss Schedule |
| Assumptions, Inputs, Drivers | Driver assumptions and inputs |
| Checks, Audit, Validation | Error-checking dashboard |

**Template Review Checklist**
- Identify which tabs exist in the template (not all templates include every schedule)
- Note any template-specific tabs not listed above
- Understand tab dependencies (e.g., which schedules feed into the main statements)
- Locate input cells vs. formula cells on each tab

### Understanding Template Structure

Before populating a template, familiarize yourself with its existing layout to ensure data is entered in the correct locations and formulas remain intact.

**Identifying Row Structure**
- Locate the model title at top of each tab
- Identify section headers and their visual separation
- Find the units row indicating $ millions, %, x, etc.
- Note column headers distinguishing Actuals vs. Estimates periods
- Confirm period labels (e.g., FY2024A, FY2025E)
- Identify input cells vs. formula cells (typically distinguished by font color)

**Identifying Column Structure**
- Confirm line item labels in leftmost column
- Verify historical years precede projection years
- Note the visual border separating historical from projected periods
- Check for consistent column order across all tabs

**Working with Named Ranges**
Templates often use named ranges for key inputs and outputs. Before entering data:
- Review existing named ranges in the template (Formulas → Name Manager in Excel)
- Common named ranges include: Revenue growth rates, cost percentages, key outputs (Net Income, EBITDA, Total Debt, Cash), scenario selector cell
- Ensure inputs are entered in cells that feed into these named ranges

### Projection Period
- Templates typically project 5 years forward from last historical year
- Verify historical (A) vs. projected (E) columns are clearly separated
- Confirm columns use fiscal year notation (e.g., FY2024A, FY2025E)

## Margin Analysis

**Note: The following margin analysis should only be performed if prompted by the user or if the template explicitly requires it. If no prompt is given, skip this section.**

Calculate and display profitability margins on the Income Statement (IS) tab to track operational efficiency and enable peer comparison.

### Core Margins to Include

| Margin | Formula | What It Measures |
|--------|---------|------------------|
| Gross Margin | Gross Profit / Revenue | Pricing power, production efficiency |
| EBITDA Margin | EBITDA / Revenue | Core operating profitability |
| EBIT Margin | EBIT / Revenue | Operating profitability after D&A |
| Net Income Margin | Net Income / Revenue | Bottom-line profitability |

### Income Statement Layout with Margins

Display margin percentages directly below each profit line item:
- Gross Margin % below Gross Profit
- EBIT Margin % below EBIT
- EBITDA Margin % below EBITDA
- Net Income Margin % below Net Income

## Credit Metrics

**Note: The following Credit analysis should only be performed if prompted by the user or if the template explicitly requires it. If no prompt is given, skip this section.**

Calculate and display credit/leverage metrics on the Balance Sheet (BS) tab to assess financial health, debt capacity, and covenant compliance.

### Core Credit Metrics to Include

| Metric | Formula | What It Measures |
|--------|---------|------------------|
| Total Debt / EBITDA | Total Debt / LTM EBITDA | Leverage multiple |
| Net Debt / EBITDA | (Total Debt - Cash) / LTM EBITDA | Leverage net of cash |
| Interest Coverage | EBITDA / Interest Expense | Ability to service debt |
| Debt / Total Cap | Total Debt / (Total Debt + Equity) | Capital structure |
| Debt / Equity | Total Debt / Total Equity | Financial leverage |
| Current Ratio | Current Assets / Current Liabilities | Short-term liquidity |
| Quick Ratio | (Current Assets - Inventory) / Current Liabilities | Immediate liquidity |

### Credit Metric Hierarchy Checks

Validate that Upside shows strongest credit profile:
- Leverage: Upside < Base < Downside (lower is better)
- Coverage: Upside > Base > Downside (higher is better)
- Liquidity: Upside > Base > Downside (higher is better)

### Covenant Compliance Tracking

If debt covenants are known, add explicit compliance checks comparing actual metrics to covenant thresholds.

## Scenario Analysis (Base / Upside / Downside)

Use a scenario toggle (dropdown) in the Assumptions tab with CHOOSE or INDEX/MATCH formulas.

| Scenario | Description |
|----------|-------------|
| Base Case | Management guidance or consensus estimates |
| Upside Case | Above-guidance growth, margin expansion |
| Downside Case | Below-trend growth, margin compression |

**Key Drivers to Sensitize**: Revenue growth, Gross margin, SG&A %, DSO/DIO/DPO, CapEx %, Interest rate, Tax rate.

**Scenario Audit Checks**: Toggle switches all statements, BS balances in all scenarios, Cash ties out, Hierarchy holds (Upside > Base > Downside for NI, EBITDA, FCF, margins).

## SEC Filings Data Extraction

If the template specifically requires pulling data from SEC filings (10-K, 10-Q), see [references/sec-filings.md](references/sec-filings.md) for detailed extraction guidance. This reference is only needed when populating templates with public company data from regulatory filings.

## Completing Model Templates

This section provides general guidance for completing any 3-statement financial model template while preserving existing formulas and ensuring data integrity.

### Step 1: Analyze the Template Structure

Before entering any data, thoroughly review the template to understand its architecture:

**Identify Input vs. Formula Cells**
- Look for visual cues (font color, cell shading) that distinguish input cells from formula cells
- Common conventions: Blue font = inputs, Black font = formulas, Green font = links to other sheets
- Use Excel's Trace Precedents/Dependents (Formulas → Trace Precedents) to understand cell relationships
- Check for named ranges that may control key inputs (Formulas → Name Manager)

**Map the Template's Flow**
- Identify which tabs feed into others (e.g., Assumptions → IS → BS → CF)
- Note any supporting schedules and their linkages to main statements
- Document the template's specific line items and structure before populating

### Step 2: Filling in Data Without Breaking Formulas

**Golden Rules for Data Entry**

| Rule | Description |
|------|-------------|
| Only edit input cells | Never overwrite cells containing formulas unless intentionally replacing the formula |
| Preserve cell references | When copying data, use Paste Values (Ctrl+Shift+V) to avoid overwriting formulas with source formatting |
| Match the template's units | Verify if template uses thousands, millions, or actual values before entering data |
| Respect sign conventions | Follow the template's existing sign convention (e.g., expenses as positive or negative) |
| Check for circular references | If the template uses iterative calculations, ensure Enable Iterative Calculation is turned on |

**Safe Data Entry Process**
1. Identify the exact cells designated for input (usually highlighted or labeled)
2. Enter historical data first, then verify formulas are calculating correctly for those periods
3. Enter assumption drivers that feed forecast calculations
4. Review calculated outputs to confirm formulas are working as intended
5. If a formula cell must be modified, document the original formula before making changes

**Handling Pre-Built Formulas**
- If formulas reference cells you haven't populated yet, expect temporary errors (#REF!, #DIV/0!) until all inputs are complete
- When formulas produce unexpected results, trace precedents to identify missing or incorrect inputs
- Never delete rows/columns without checking for formula dependencies across all tabs

### Step 3: Validating Formulas

**Formula Integrity Checks**

Before relying on template outputs, validate that formulas are functioning correctly:

| Check Type | Method |
|------------|--------|
| Trace precedents | Select a formula cell → Formulas → Trace Precedents to verify it references correct inputs |
| Trace dependents | Verify key inputs flow to expected output cells |
| Evaluate formula | Use Formulas → Evaluate Formula to step through complex calculations |
| Check for hardcodes | Projection formulas should reference assumptions, not contain hardcoded values |
| Test with known values | Input simple test values to verify formulas produce expected results |
| Cross-tab consistency | Ensure the same formula logic applies across all projection periods |

**Common Formula Issues to Watch For**
- Mixed absolute/relative references causing incorrect results when copied across periods
- Broken links to external files or deleted ranges (#REF! errors)
- Division by zero in early periods before revenue ramps (#DIV/0! errors)
- Circular reference warnings (may be intentional for interest calculations)
- Inconsistent formulas across projection columns (use Ctrl+\ to find differences)

**Validating Cross-Tab Linkages**
- Confirm values that appear on multiple tabs are linked (not duplicated)
- Verify schedule totals tie to corresponding line items on main statements
- Check that period labels align across all tabs

### Step 4: Quality Checks by Sheet

Perform these validation checks on each sheet after populating the template:

**Income Statement (IS) Quality Checks**
- Revenue figures match source data for historical periods
- All expense line items sum to reported totals
- Subtotals (Gross Profit, EBIT, EBT, Net Income) calculate correctly
- Tax calculation logic is appropriate (handles losses correctly)
- Forecast drivers reference assumptions tab (no hardcodes)
- Period-over-period changes are directionally reasonable

**Balance Sheet (BS) Quality Checks**
- Assets = Liabilities + Equity for every period (primary check)
- Cash balance matches Cash Flow Statement ending cash
- Working capital accounts tie to supporting schedules (if applicable)
- Retained Earnings rolls forward correctly: Prior RE + Net Income - Dividends +/- Adjustments = Ending RE
- Debt balances tie to debt schedule (if applicable)
- All balance sheet items have appropriate signs (assets positive, most liabilities positive)

**Cash Flow Statement (CF) Quality Checks**
- Net Income at top of CFO matches Income Statement Net Income
- Non-cash add-backs (D&A, SBC, etc.) tie to their source schedules/statements
- Working capital changes have correct signs (increase in asset = use of cash = negative)
- CapEx ties to PP&E schedule or fixed asset roll-forward
- Financing activities tie to changes in debt and equity accounts on BS
- Ending Cash matches Balance Sheet Cash
- Beginning Cash equals prior period Ending Cash

**Supporting Schedule Quality Checks**
- Opening balances equal prior period closing balances
- Roll-forward logic is complete (Beginning + Additions - Deductions = Ending)
- Schedule totals tie to main statement line items
- Assumptions used in calculations match Assumptions tab

### Step 5: Cross-Statement Integrity Checks

After validating individual sheets, confirm the three statements are properly integrated:

| Check | Formula | Expected Result |
|-------|---------|-----------------|
| Balance Sheet Balance | Assets - Liabilities - Equity | = 0 |
| Cash Tie-Out | CF Ending Cash - BS Cash | = 0 |
| Net Income Link | IS Net Income - CF Starting Net Income | = 0 |
| Retained Earnings | Prior RE + NI - Dividends - BS Ending RE | = 0 (adjust for SBC/other items as needed) |

### Step 6: Final Review

Before considering the model complete:
- Toggle through all scenarios (if applicable) to verify checks pass in each case
- Review all #REF!, #DIV/0!, #VALUE!, and #NAME? errors and resolve or document
- Confirm all input cells have been populated (search for placeholder values)
- Verify units are consistent across all tabs
- Save a clean version before making any additional modifications

## Model Validation and Audit

This section consolidates all validation checks and audit procedures for completed templates.

### Core Linkages (Must Always Hold)

See [references/formulas.md](references/formulas.md) for all formula details.

| Check | Formula | Expected Result |
|-------|---------|-----------------|
| Balance Sheet Balance | Assets - Liabilities - Equity | = 0 |
| Cash Tie-Out | CF Ending Cash - BS Cash | = 0 |
| Cash Monthly vs Annual | Closing Cash (Monthly) - Closing Cash (Annual) | = 0 |
| Net Income Link | IS Net Income - CF Starting Net Income | = 0 |
| Retained Earnings | Prior RE + NI + SBC - Dividends - BS Ending RE | = 0 |
| Equity Financing | ΔCommon Stock/APIC (BS) - Equity Issuance (CFF) | = 0 |
| Year 0 Equity | Equity Raised (Year 0) - Beginning Equity Capital (Year 1) | = 0 |

### Sign Convention Reference

| Statement | Item | Sign Convention |
|-----------|------|-----------------|
| CFO | D&A, SBC | Positive (add-back) |
| CFO | ΔAR (increase) | Negative (use of cash) |
| CFO | ΔAP (increase) | Positive (source of cash) |
| CFI | CapEx | Negative |
| CFF | Debt issuance | Positive |
| CFF | Debt repayments | Negative |
| CFF | Dividends | Negative |

### Circular Reference Handling

Interest expense creates circularity: Interest → Net Income → Cash → Debt Balance → Interest

Enable iterative calculation in Excel: File → Options → Formulas → Enable iterative calculation. Set maximum iterations to 100, maximum change to 0.001. Add a circuit breaker toggle in Assumptions tab.

### Check Categories

**Section 1: Currency Consistency**
- Currency identified and documented in Assumptions
- All tabs use consistent currency symbol and scale
- Units row matches model currency

**Section 2: Balance Sheet Integrity**
- Assets = Liabilities + Equity (for each period)
- Formula: Assets - Liabilities - Equity (must = 0)

**Section 3: Cash Flow Integrity**
- Cash ties to BS (CF Ending Cash = BS Cash)
- Cash Monthly vs Annual: Closing Cash (Monthly) = Closing Cash (Annual)
- NI ties to IS (CF Net Income = IS Net Income)
- D&A ties to schedule
- SBC ties to IS
- ΔAR, ΔInventory, ΔAP tie to WC schedule
- CapEx ties to DA schedule

**Section 4: Retained Earnings**
- RE roll-forward check: Prior RE + NI + SBC - Dividends = Ending RE
- Show component breakdown for debugging

**Section 5: Working Capital**
- AR, Inventory, AP tie to BS
- DSO, DIO, DPO reasonability checks (flag if outside normal ranges)

**Section 6: Debt Schedule**
- Total Debt ties to BS (Current + LT Debt)
- Interest calculation ties to IS

**Section 6b: Equity Financing**
- Equity issuance proceeds tie to BS Common Stock/APIC increase
- Cash increase from equity = Equity account increase (must balance)
- Equity Raise Tie-Out: ΔCommon Stock/APIC (BS) = Equity Issuance (CFF) (must = 0)
- Year 0 Equity Tie-Out: Equity Raised (Year 0) = Beginning Equity Capital (Year 1)

**Section 6c: NOL Schedule**
- Beginning NOL (Year 1 / Formation) = 0 (new business starts with zero NOL)
- NOL increases only when EBT < 0 (losses must be realized to generate NOL)
- DTA ties to BS (NOL Schedule DTA = BS Deferred Tax Asset)
- NOL utilization ≤ 80% of EBT (post-2017 federal limitation)
- NOL balance is non-negative (cannot utilize more than available)
- NOL generated only when EBT < 0
- Tax expense = 0 when taxable income ≤ 0

**Section 7: Scenario Hierarchy**
- Absolute metrics: Upside > Base > Downside (NI, EBITDA, FCF)
- Margins: Upside > Base > Downside (GM%, EBITDA%, NI%)
- Credit metrics: Upside < Base < Downside for leverage (inverted)

**Section 8: Formula Integrity**
- COGS, S&M, G&A, R&D, SBC driven by % of Revenue (no hardcodes)
- Consistent formulas across projection years
- No #REF!, #DIV/0!, #VALUE! errors

**Section 9: Credit Metric Thresholds**
- Flag metrics as Green/Yellow/Red based on covenant thresholds
- Summary of any red flags

### Master Check Formula

Aggregate all section statuses into a single master check:
- If all sections pass → "✓ ALL CHECKS PASS"
- If any section fails → "✗ ERRORS DETECTED - REVIEW BELOW"

### Quick Debug Workflow

When Master Status shows errors:
1. Scroll to find red-highlighted sections
2. Identify which check category has failures
3. Navigate to source tab to investigate
4. Fix the underlying issue
5. Return to Checks tab to verify resolution
