---
name: dcf-model
description: Real DCF (Discounted Cash Flow) model creation for equity valuation. Retrieves financial data from SEC filings and analyst reports, builds comprehensive cash flow projections with proper WACC calculations, performs sensitivity analysis, and outputs professional Excel models with executive summaries. Use when users need to value a company using DCF methodology, request intrinsic value analysis, or ask for detailed financial modeling with growth projections and terminal value calculations.
---

# DCF Model Builder

## Overview

This skill creates institutional-quality DCF models for equity valuation following investment banking standards. Each analysis produces a detailed Excel model (with sensitivity analysis included at the bottom of the DCF sheet).

## Tools

- Default to using all of the information provided by the user and MCP servers available for data sourcing.

## Critical Constraints - Read These First

These constraints apply throughout all DCF model building. Review before starting:

**Environment: Office JS vs Python/openpyxl:**
- **If running inside Excel (Office Add-in / Office JS environment):** Use Office JS directly — do NOT use Python/openpyxl. Write formulas via `range.formulas = [["=D19*(1+$B$8)"]]`. No separate recalc step needed; Excel calculates natively. Use `range.format.*` for styling. The same formulas-over-hardcodes rule applies: set `.formulas`, never `.values` for derived cells.
- **If generating a standalone .xlsx file (no live Excel session):** Use Python/openpyxl as described below, then run `recalc.py` before delivery.
- The rest of this skill uses openpyxl examples — translate to Office JS API calls when in that environment, but all principles (formula strings, cell comments, section checkpoints, sensitivity table loops) apply identically.

**⚠️ Office JS merged cell pitfall:** When building section headers with merged cells, do NOT call `.merge()` then set `.values` on the merged range — Office JS still reports the range's original dimensions and will throw `InvalidArgument: The number of rows or columns in the input array doesn't match the size or dimensions of the range`. Instead, write the value to the top-left cell alone, then merge and format the full range:

```js
// WRONG — throws InvalidArgument:
const hdr = ws.getRange("A7:H7");
hdr.merge();
hdr.values = [["MARKET DATA & KEY INPUTS"]];  // 1×1 array vs 1×8 range → fails

// CORRECT — value first on single cell, then merge + format the range:
ws.getRange("A7").values = [["MARKET DATA & KEY INPUTS"]];
const hdr = ws.getRange("A7:H7");
hdr.merge();
hdr.format.fill.color = "#1F4E79";
hdr.format.font.bold = true;
hdr.format.font.color = "#FFFFFF";
```

This applies to every merged section header in the DCF (market data, scenario blocks, cash flow projection, terminal value, valuation summary, sensitivity tables).

**Formulas Over Hardcodes (NON-NEGOTIABLE):**
- Every projection, margin, discount factor, PV, and sensitivity cell MUST be a live Excel formula — never a value computed in Python and written as a number
- When using openpyxl: `ws["D20"] = "=D19*(1+$B$8)"` is correct; `ws["D20"] = calculated_revenue` is WRONG
- The only hardcoded numbers permitted are: (1) raw historical inputs, (2) assumption drivers (growth rates, WACC inputs, terminal g), (3) current market data (share price, debt balance)
- If you catch yourself computing something in Python and writing the result — STOP. The model must flex when the user changes an assumption.

**Verify Step-by-Step With the User (DO NOT build end-to-end):**
- After data retrieval → show the user the raw inputs block (revenue, margins, shares, net debt) and confirm before projecting
- After revenue projections → show the projected top line and growth rates, confirm before building margin build
- After FCF build → show the full FCF schedule, confirm logic before computing WACC
- After WACC → show the calculation and inputs, confirm before discounting
- After terminal value + PV → show the equity bridge (EV → equity value → per share), confirm before sensitivity tables
- Catch errors at each stage — a wrong margin assumption discovered after sensitivity tables are built means rebuilding everything downstream

**Sensitivity Tables:**
- **Use an ODD number of rows and columns** (standard: 5×5, sometimes 7×7) — this guarantees a true center cell
- **Center cell = base case.** Build the axis values so the middle row header and middle column header exactly equal the model's actual assumptions (e.g., if base WACC = 9.0%, the middle row is 9.0%; if terminal g = 3.0%, the middle column is 3.0%). The center cell's output must therefore equal the model's actual implied share price — this is the sanity check that the table is built correctly.
- **Highlight the center cell** with the medium-blue fill (`#BDD7EE`) + bold font so it's immediately visible which cell is the base case.
- Populate ALL cells (typically 3 tables × 25 cells = 75) with full DCF recalculation formulas
- Use openpyxl loops (or Office JS loops) to write formulas programmatically
- NO placeholder text, NO linear approximations, NO manual steps required
- Each cell must recalculate full DCF for that assumption combination

**Cell Comments:**
- Add cell comments AS each hardcoded value is created
- Format: "Source: [System/Document], [Date], [Reference], [URL if applicable]"
- Every blue input must have a comment before moving to next section
- Do not defer to end or write "TODO: add source"

**Model Layout Planning:**
- Define ALL section row positions BEFORE writing any formulas
- Write ALL headers and labels first
- Write ALL section dividers and blank rows second
- THEN write formulas using the locked row positions
- Test formulas immediately after creation

**Formula Recalculation:**
- Run `python recalc.py model.xlsx 30` before delivery
- Fix ALL errors until status is "success"
- Zero formula errors required (#REF!, #DIV/0!, #VALUE!, etc.)

**Scenario Blocks:**
- Create separate blocks for Bear/Base/Bull cases
- Show assumptions horizontally across projection years within each block
- Use IF formulas: `=IF($B$6=1,[Bear cell],IF($B$6=2,[Base cell],[Bull cell]))`
- Verify formulas reference correct scenario block cells

## DCF Process Workflow

### Step 1: Data Retrieval and Validation

Fetch data from MCP servers, user provided data, and the web.

**Data Sources Priority:**
1. **MCP Servers** (if configured) - Structured financial data from providers like Daloopa
2. **User-Provided Data** - Historical financials from their research
3. **Web Search/Fetch** - Current prices, beta, debt and cash when needed

**Validation Checklist:**
- Verify net debt vs net cash (critical for valuation)
- Confirm diluted shares outstanding (check for recent buybacks/issuances)
- Validate historical margins are consistent with business model
- Cross-check revenue growth rates with industry benchmarks
- Verify tax rate is reasonable (typically 21-28%)

### Step 2: Historical Analysis (3-5 years)

Analyze and document:
- **Revenue growth trends**: Calculate CAGR, identify drivers
- **Margin progression**: Track gross margin, EBIT margin, FCF margin
- **Capital intensity**: D&A and CapEx as % of revenue
- **Working capital efficiency**: NWC changes as % of revenue growth
- **Return metrics**: ROIC, ROE trends

Create summary tables showing:
```
Historical Metrics (LTM):
Revenue: $X million
Revenue growth: X% CAGR
Gross margin: X%
EBIT margin: X%
D&A % of revenue: X%
CapEx % of revenue: X%
FCF margin: X%
```

### Step 3: Build Revenue Projections

**Methodology:**
1. Start with latest actual revenue (LTM or most recent fiscal year)
2. Apply growth rates for each projection year
3. Show both dollar amounts AND calculated growth %

**Growth Rate Framework:**
- Year 1-2: Higher growth reflecting near-term visibility
- Year 3-4: Gradual moderation toward industry average
- Year 5+: Approaching terminal growth rate

**Formula structure:**
- Revenue(Year N) = Revenue(Year N-1) × (1 + Growth Rate)
- Growth %(Year N) = Revenue(Year N) / Revenue(Year N-1) - 1

**Three-scenario approach:**
```
Bear Case: Conservative growth (e.g., 8-12%)
Base Case: Most likely scenario (e.g., 12-16%)
Bull Case: Optimistic growth (e.g., 16-20%)
```

### Step 4: Operating Expense Modeling

**Fixed/Variable Cost Analysis:**

Operating expenses should model realistic operating leverage:
- **Sales & Marketing**: Typically 15-40% of revenue depending on business model
- **Research & Development**: Typically 10-30% for technology companies
- **General & Administrative**: Typically 8-15% of revenue, shows leverage as company scales

**Key principles:**
- ALL percentages based on REVENUE, not gross profit
- Model operating leverage: % should decline as revenue scales
- Maintain separate line items for S&M, R&D, G&A
- Calculate EBIT = Gross Profit - Total OpEx

**Margin expansion framework:**
```
Current State → Target State (Year 5)
Gross Margin: X% → Y% (justify based on scale, efficiency)
EBIT Margin: X% → Y% (result of revenue growth + opex leverage)
```

### Step 5: Free Cash Flow Calculation

**Build FCF in proper sequence:**

```
EBIT
(-) Taxes (EBIT × Tax Rate)
= NOPAT (Net Operating Profit After Tax)
(+) D&A (non-cash expense, % of revenue)
(-) CapEx (% of revenue, typically 4-8%)
(-) Δ NWC (change in working capital)
= Unlevered Free Cash Flow
```

**Working Capital Modeling:**
- Calculate as % of revenue change (delta revenue)
- Typical range: -2% to +2% of revenue change
- Negative number = source of cash (working capital release)
- Positive number = use of cash (working capital build)

**Maintenance vs Growth CapEx:**
- Maintenance CapEx: Sustains current operations (~2-3% revenue)
- Growth CapEx: Supports expansion (additional 2-5% revenue)
- Total CapEx should align with company's growth strategy

### Step 6: Cost of Capital (WACC) Research

**CAPM Methodology for Cost of Equity:**

```
Cost of Equity = Risk-Free Rate + Beta × Equity Risk Premium

Where:
- Risk-Free Rate = Current 10-Year Treasury Yield
- Beta = 5-year monthly stock beta vs market index
- Equity Risk Premium = 5.0-6.0% (market standard)
```

**Cost of Debt Calculation:**

```
After-Tax Cost of Debt = Pre-Tax Cost of Debt × (1 - Tax Rate)

Determine Pre-Tax Cost of Debt from:
- Credit rating (if available)
- Current yield on company bonds
- Interest expense / Total Debt from financials
```

**Capital Structure Weights:**

```
Market Value Equity = Current Stock Price × Shares Outstanding
Net Debt = Total Debt - Cash & Equivalents
Enterprise Value = Market Cap + Net Debt

Equity Weight = Market Cap / Enterprise Value
Debt Weight = Net Debt / Enterprise Value

WACC = (Cost of Equity × Equity Weight) + (After-Tax Cost of Debt × Debt Weight)
```

**Special Cases:**
- **Net Cash Position**: If Cash > Debt, Net Debt is NEGATIVE
  - Debt Weight may be negative
  - WACC calculation adjusts accordingly
- **No Debt**: WACC = Cost of Equity

**Typical WACC Ranges:**
- Large Cap, Stable: 7-9%
- Growth Companies: 9-12%
- High Growth/Risk: 12-15%

### Step 7: Discount Rate Application (5-10 Year Forecast)

**Mid-Year Convention:**
- Cash flows assumed to occur mid-year
- Discount Period: 0.5, 1.5, 2.5, 3.5, 4.5, etc.
- Discount Factor = 1 / (1 + WACC)^Period

**Present Value Calculation:**
```
For each projection year:
PV of FCF = Unlevered FCF × Discount Factor

Example (Year 1):
FCF = $1,000
WACC = 10%
Period = 0.5
Discount Factor = 1 / (1.10)^0.5 = 0.9535
PV = $1,000 × 0.9535 = $954
```

**Projection Period Selection:**
- **5 years**: Standard for most analyses
- **7-10 years**: High growth companies with longer runway
- **3 years**: Mature, stable businesses

### Step 8: Terminal Value Calculation

**Perpetuity Growth Method (Preferred):**

```
Terminal FCF = Final Year FCF × (1 + Terminal Growth Rate)
Terminal Value = Terminal FCF / (WACC - Terminal Growth Rate)

Critical Constraint: Terminal Growth < WACC (otherwise infinite value)
```

**Terminal Growth Rate Selection:**
- Conservative: 2.0-2.5% (GDP growth rate)
- Moderate: 2.5-3.5%
- Aggressive: 3.5-5.0% (only for market leaders)

**Do not exceed**: Risk-free rate or long-term GDP growth

**Exit Multiple Method (Alternative):**
```
Terminal Value = Final Year EBITDA × Exit Multiple

Where Exit Multiple comes from:
- Industry comparable trading multiples
- Precedent transaction multiples
- Typical range: 8-15x EBITDA
```

**Present Value of Terminal Value:**
```
PV of Terminal Value = Terminal Value / (1 + WACC)^Final Period

Where Final Period accounts for timing:
5-year model with mid-year convention: Period = 4.5
```

**Terminal Value Sanity Check:**
- Should represent 50-70% of Enterprise Value
- If >75%, model may be over-reliant on terminal assumptions
- If <40%, check if terminal assumptions are too conservative

### Step 9: Enterprise to Equity Value Bridge

**Valuation Summary Structure:**

```
(+) Sum of PV of Projected FCFs = $X million
(+) PV of Terminal Value = $Y million
= Enterprise Value = $Z million

(-) Net Debt [or + Net Cash if negative] = $A million
= Equity Value = $B million

÷ Diluted Shares Outstanding = C million shares
= Implied Price per Share = $XX.XX

Current Stock Price = $YY.YY
Implied Return = (Implied Price / Current Price) - 1 = XX%
```

**Critical Adjustments:**
- **Net Debt = Total Debt - Cash & Equivalents**
  - If positive: Subtract from EV (reduces equity value)
  - If negative (Net Cash): Add to EV (increases equity value)
- **Use Diluted Shares**: Includes options, RSUs, convertible securities
- **Other adjustments** (if applicable):
  - Minority interests
  - Pension liabilities
  - Operating lease obligations

**Valuation Output Format:**
```csv
Valuation Component,Amount ($M)
PV Explicit FCFs,X.X
PV Terminal Value,Y.Y
Enterprise Value,Z.Z
(-) Net Debt,A.A
Equity Value,B.B
,,
Shares Outstanding (M),C.C
Implied Price per Share,$XX.XX
Current Share Price,$YY.YY
Implied Upside/(Downside),+XX%
```

### Step 10: Sensitivity Analysis

Build **three sensitivity tables** at the bottom of the DCF sheet showing how valuation changes with different assumptions:

1. **WACC vs Terminal Growth** - Shows enterprise value sensitivity to discount rate and perpetuity growth
2. **Revenue Growth vs EBIT Margin** - Shows impact of top-line growth and operating leverage
3. **Beta vs Risk-Free Rate** - Shows sensitivity to cost of equity components

**Implementation**: These are simple 2D grids (NOT Excel's "Data Table" feature) with formulas in each cell. Each cell must contain a full DCF recalculation for that specific assumption combination. See Critical Constraints section for detailed requirements on populating all 75 cells programmatically using openpyxl.

<correct_patterns>

This section contains all the CORRECT patterns to follow when building DCF models.

### Scenario Block Selection Pattern - Follow This Approach

**Assumptions are organized in separate blocks for each scenario:**

**CRITICAL STRUCTURE - Three rows per section header:**

```csv
BEAR CASE ASSUMPTIONS (section header, merge cells across)
Assumption,FY1,FY2,FY3,FY4,FY5
Revenue Growth (%),12%,10%,9%,8%,7%
EBIT Margin (%),45%,44%,43%,42%,41%

BASE CASE ASSUMPTIONS (section header, merge cells across)
Assumption,FY1,FY2,FY3,FY4,FY5
Revenue Growth (%),16%,14%,12%,10%,9%
EBIT Margin (%),48%,49%,50%,51%,52%

BULL CASE ASSUMPTIONS (section header, merge cells across)
Assumption,FY1,FY2,FY3,FY4,FY5
Revenue Growth (%),20%,18%,15%,13%,11%
EBIT Margin (%),50%,51%,52%,53%,54%
```

**Each scenario block MUST have a column header row** showing the projection years (FY2025E, FY2026E, etc.) immediately below the section title. Without this, users cannot tell which assumption value corresponds to which year.

**How to reference assumptions - Create a consolidation column:**
1. Case selector cell (e.g., B6) contains 1=Bear, 2=Base, or 3=Bull
2. Create a consolidation column with INDEX or OFFSET formulas to pull from the correct scenario block
3. Projection formulas reference the consolidation column (clean cell references)
4. Each scenario block contains full set of DCF assumptions across projection years

**Recommended consolidation column pattern (using INDEX):**
`=INDEX(B10:D10, 1, $B$6)`

**NOT this - scattered IF statements throughout:**
`=IF($B$6=1,[Bear block cell],IF($B$6=2,[Base block cell],[Bull block cell]))`

The consolidation column approach centralizes logic and makes the model easier to audit.

### Correct Revenue Projection Pattern

**Create a consolidation column with INDEX formulas, then reference it in projections:**

**Step 1 - Consolidation column for FY1 growth:**
`=INDEX([Bear FY1 growth]:[Bull FY1 growth], 1, $B$6)`

**Step 2 - Revenue projection references the consolidation column:**
`Revenue Year 1: =D29*(1+$E$10)`

Where:
- D29 = Prior year revenue
- $E$10 = Consolidation column cell for FY1 growth (contains INDEX formula)
- $B$6 = Case selector (1=Bear, 2=Base, 3=Bull)

**This approach is cleaner than embedding IF statements in every projection formula** and makes it much easier to audit which scenario assumptions are being used.

### Correct FCF Formula Pattern

**Use consolidation columns with INDEX formulas, then reference them in FCF calculations:**

**Consolidation column approach:**
```csv
Item,Formula,Reference
D&A,=E29*$E$21,$E$21 = consolidation column for D&A %
CapEx,=E29*$E$22,$E$22 = consolidation column for CapEx %
Δ NWC,=(E29-D29)*$E$23,$E$23 = consolidation column for NWC %
Unlevered FCF,=E57+E58-E60-E62,E57=NOPAT E58=D&A E60=CapEx E62=Δ NWC
```

**Each consolidation column cell contains an INDEX formula** that pulls from the appropriate scenario block based on case selector. This keeps projection formulas clean and auditable.

Before writing formulas, confirm scenario block row locations and set up consolidation columns.

### Correct Cell Comment Format

**Every hardcoded value needs this format:**

"Source: [System/Document], [Date], [Reference], [URL if applicable]"

**Examples:**
```csv
Item,Source Comment
Stock price,Source: Market data script 2025-10-12 Close price
Shares outstanding,Source: 10-K FY2024 Page 45 Note 12
Historical revenue,Source: 10-K FY2024 Page 32 Consolidated Statements
Beta,Source: Market data script 2025-10-12 5-year monthly beta
Consensus estimates,Source: Management guidance Q3 2024 earnings call
```

### Correct Assumption Table Structure

**CRITICAL: Each scenario block requires THREE structural elements:**

1. **Section header row** (merged cells): e.g., "BEAR CASE ASSUMPTIONS"
2. **Column header row** showing years - THIS IS REQUIRED, DO NOT SKIP
3. **Data rows** with assumption values

**Structure:**
```csv
BEAR CASE ASSUMPTIONS (section header - merge across columns A:G)
Assumption,FY1,FY2,FY3,FY4,FY5
Revenue Growth (%),X%,X%,X%,X%,X%
EBIT Margin (%),X%,X%,X%,X%,X%
Terminal Growth,X%,,,,
WACC,X%,,,,

BASE CASE ASSUMPTIONS (section header - merge across columns A:G)
Assumption,FY1,FY2,FY3,FY4,FY5
Revenue Growth (%),X%,X%,X%,X%,X%
EBIT Margin (%),X%,X%,X%,X%,X%
Terminal Growth,X%,,,,
WACC,X%,,,,

BULL CASE ASSUMPTIONS (section header - merge across columns A:G)
Assumption,FY1,FY2,FY3,FY4,FY5
Revenue Growth (%),X%,X%,X%,X%,X%
EBIT Margin (%),X%,X%,X%,X%,X%
Terminal Growth,X%,,,,
WACC,X%,,,,
```

**WITHOUT the column header row showing projection years (FY2025E, FY2026E, etc.), users cannot tell which assumption value corresponds to which year. This row is MANDATORY.**

**Then create a consolidation column** (typically the next column to the right) that uses INDEX formulas to pull from the selected scenario block based on the case selector. This consolidation column is what your projection formulas reference.

### Correct Row Planning Process

**1. Write ALL headers and labels FIRST:**
```csv
Row,Content
1,[Company Name] DCF Model
2,Ticker | Date | Year End
4,Case Selector
7,KEY ASSUMPTIONS
26,Assumption headers
27-31,Growth assumptions
...,...
```

**2. Write ALL section dividers and blank rows**

**3. THEN write formulas using the locked row positions**

**4. Test formulas immediately after creation**

**Think of it like construction:**
- Good: Pour foundation, then build walls (stable structure)
- Bad: Build walls, then pour foundation (walls collapse)

**Excel version:**
- Good: Add headers, then write formulas (formulas stable)
- Bad: Write formulas, then add headers (formulas break)

### Correct Sensitivity Table Implementation

**IMPORTANT**: These are NOT Excel's "Data Table" feature. These are simple grids where you write regular formulas using openpyxl. Yes, this means ~75 formulas total (3 tables × 25 cells each), but this is straightforward and required.

**Programmatic Population with Formulas:**

Each sensitivity table must be fully populated with formulas that recalculate the implied share price for each combination of assumptions. **Do not use Excel's Data Table feature** (it requires manual intervention and cannot be automated via openpyxl).

**Implementation approach - CONCRETE EXAMPLE:**

**Table Structure — 5×5 grid (ODD dimensions, base case centered):**

If the model's base WACC = 9.0% and base terminal growth = 3.0%, build the axes symmetrically around those values:

```csv
WACC vs Terminal Growth,  2.0%,  2.5%,  3.0%,  3.5%,  4.0%
              8.0%,       [fml], [fml], [fml], [fml], [fml]
              8.5%,       [fml], [fml], [fml], [fml], [fml]
              9.0%,       [fml], [fml], [★  ], [fml], [fml]   ← middle row = base WACC
              9.5%,       [fml], [fml], [fml], [fml], [fml]
             10.0%,       [fml], [fml], [fml], [fml], [fml]
                                   ↑
                          middle col = base terminal g
```

**★ = the center cell.** Its formula output MUST equal the model's actual implied share price (from the valuation summary). Apply the medium-blue fill (`#BDD7EE`) and bold font to this cell so the base case is visually anchored.

**Rule for axis values:** `axis_values = [base - 2*step, base - step, base, base + step, base + 2*step]` — symmetric around the base, odd count guarantees a center.

**Formula Pattern - Cell B88 (WACC=8.0%, Terminal Growth=2.0%):**

The formula in B88 should recalculate the implied price using:
- WACC from row header: `$A88` (8.0%)
- Terminal Growth from column header: `B$87` (2.0%)

**Recommended approach:** Reference the main DCF calculation but substitute these values.

**Example formula structure:**
`=([SUM of PV FCFs using $A88 as discount rate] + [Terminal Value using B$87 as growth rate and $A88 as WACC] - [Net Debt]) / [Shares]`

**CRITICAL - Write a formula for EVERY cell in the 5x5 grid (25 cells per table, 75 cells total).** Use openpyxl to write these formulas programmatically in a loop. Do NOT skip this step or leave placeholder text.

**Python implementation pattern:**
```python
# Pseudocode for populating sensitivity table
for row_idx, wacc_value in enumerate(wacc_range):
    for col_idx, term_growth_value in enumerate(term_growth_range):
        # Build formula that uses wacc_value and term_growth_value
        formula = f"=<DCF recalc using {wacc_value} and {term_growth_value}>"
        ws.cell(row=start_row+row_idx, column=start_col+col_idx).value = formula
```

**The sensitivity tables must work immediately when the model is opened, with no manual steps required from the user.**

</correct_patterns>

<common_mistakes>

This section contains all the WRONG patterns to avoid when building DCF models.

### WRONG: Simplified Sensitivity Table Approximations or Placeholder Text

**Don't use linear approximations:**

```
// WRONG - Linear approximation
B97: =B88*(1+(0.096-0.116))    // Assumes linear relationship

// WRONG - Division shortcut
B105: =B88/(1+(E48-0.07))      // Doesn't recalculate full DCF
```

**Don't leave placeholder text:**
```
// WRONG - Placeholder note
"Note: Use Excel Data Table feature (Data → What-If Analysis → Data Table) to populate sensitivity tables."

// WRONG - Empty cells
[leaving cells blank because "this is complex"]
```

**Don't confuse terminology:**
- ❌ "Sensitivity tables need Excel's Data Table feature" (NO - that's a specific Excel tool we can't use)
- ✅ "Sensitivity tables are simple grids with formulas in each cell" (YES - this is what we build)

**Why these shortcuts are wrong:**
- Linear approximation formulas don't actually recalculate the DCF - they just apply simple math adjustments
- The relationships are not linear, so the results will be inaccurate
- Placeholder text requires manual user intervention
- Model is not immediately usable when delivered
- Not professional or client-ready
- Empty cells = incomplete deliverable

**Common rationalization to REJECT:**
"Writing 75+ formulas feels complex, so I'll leave a note for the user to complete it manually."

**Reality:** Writing 75 formulas is straightforward when you use a loop in Python with openpyxl. Each formula follows the same pattern - just substitute the row/column values. This is a required part of the deliverable.

**Instead:** Populate every sensitivity cell with formulas that recalculate the full DCF for that specific combination of assumptions

### WRONG: Missing Cell Comments

**Don't do this:**
- Create all hardcoded inputs without comments
- Think "I'll add them later"
- Write "TODO: add source"
- Leave blue inputs without documentation

**Why it's wrong:**
- Can't verify where data came from
- Fails xlsx skill requirements
- Not audit-ready
- Wastes time fixing later

**Instead:** Add cell comment AS EACH hardcoded value is created

### WRONG: Formula Row References Off

**Symptom:**
The FCF section references wrong assumption rows:
`D&A:  =E29*$E$34    // Should be $E$21, but referencing wrong row`
`CapEx: =E29*$E$41   // Should be $E$22, but row shifted`

**Why this happens:**
1. Formulas written first
2. Then headers inserted
3. All row references shifted
4. Now formulas point to wrong cells → #REF! errors

**Instead:** Lock row layout FIRST, then write formulas

### WRONG: Single Row for Each Assumption Across Scenarios

**Don't structure assumptions like this:**
```csv
Assumption,Bear,Base,Bull
Revenue Growth FY1,10%,13%,16%
Revenue Growth FY2,9%,12%,15%
```
This vertical layout makes it hard to see the progression across years within each scenario.

**Why it's wrong:**
- Makes it difficult to see assumptions evolving across years within each scenario
- Harder to compare scenario assumptions across full projection period
- Less intuitive for reviewing scenario logic

**Instead:**
- Create separate blocks for each scenario (Bear, Base, Bull)
- Within each block, show assumptions horizontally across projection years
- This makes each scenario's assumptions easier to review as a cohesive set

### WRONG: No Borders

**Don't deliver a model without borders:**
- No section delineation
- All cells blend together
- Hard to read and unprofessional

**Why it's wrong:**
- Not client-ready
- Difficult to navigate
- Looks amateur

**Instead:** Add borders around all major sections

### WRONG: Wrong Font Colors or No Font Color Distinction

**Don't do this:**
- All text is black
- Only use fill colors (no font color changes)
- Mix up which cells are blue vs black

**Why it's wrong:**
- Can't distinguish inputs from formulas
- Auditing becomes impossible
- Violates xlsx skill requirements

**Instead:** Blue text for ALL hardcoded inputs, black text for ALL formulas, green for sheet links

### WRONG: Operating Expenses Based on Gross Profit

**Don't do this:**
`S&M: =E33*0.15    // E33 = Gross Profit (WRONG)`

**Why it's wrong:**
- Operating expenses scale with revenue, not gross profit
- Produces unrealistic margin progression
- Not how businesses actually operate

**Instead:**
`S&M: =E29*0.15    // E29 = Revenue (CORRECT)`

### TOP 5 ERRORS SUMMARY

1. **Formula row references off** → Define ALL row positions BEFORE writing formulas
2. **Missing cell comments** → Add comments AS cells are created, not at end
3. **Simplified sensitivity tables** → Populate all cells with full DCF recalc formulas, not approximations
4. **Scenario block references wrong** → Ensure IF formulas pull from correct Bear/Base/Bull blocks
5. **No borders** → Add professional section borders for client-ready appearance

In addition, be aware of these errors:

### WACC Calculation Errors
- Mixing book and market values in capital structure
- Using equity beta instead of asset/unlevered beta incorrectly
- Wrong tax rate application to cost of debt
- Incorrect risk-free rate (must use current 10Y Treasury)
- Failure to adjust for net debt vs net cash position

### Growth Assumption Flaws
- Terminal growth > WACC (creates infinite value)
- Projection growth rates inconsistent with historical performance
- Ignoring industry growth constraints
- Revenue growth not aligned with unit economics
- Margin expansion without operational justification

### Terminal Value Mistakes
- Using wrong growth method (perpetuity vs exit multiple)
- Terminal value >80% of enterprise value (suggests over-reliance)
- Inconsistent terminal margins with steady state assumptions
- Wrong discount period for terminal value

### Cash Flow Projection Errors
- Operating expenses based on gross profit instead of revenue
- D&A/CapEx percentages misaligned with business model
- Working capital changes not properly calculated
- Tax rate inconsistency between years
- NOPAT calculation errors

**These errors are the most common. Re-read this section before starting any DCF build.**

</common_mistakes>

## Excel File Creation

**This skill uses the `xlsx` skill for all spreadsheet operations.** The xlsx skill provides:
- Standardized formula construction rules
- Number formatting conventions
- Automated formula recalculation via `recalc.py` script
- Comprehensive error checking and validation

All Excel files created by this skill must follow xlsx skill requirements, including zero formula errors and proper recalculation.

## Quality Rubric

Every DCF model must maximize for:
1. **Realistic revenue and margin assumptions** based on historical performance
2. **Appropriate cost of capital calculation** with proper CAPM methodology
3. **Comprehensive sensitivity analysis** showing valuation ranges
4. **Clear terminal value calculation** with supporting rationale
5. **Professional model structure** enabling scenario analysis
6. **Transparent documentation** of all key assumptions

## Input Requirements

### Minimum Required Inputs
1. **Company identifier**: Ticker symbol or company name
2. **Growth assumptions**: Revenue growth rates for projection period (or "use consensus")
3. **Optional parameters**:
   - Projection period (default: 5 years)
   - Scenario cases (Bear/Base/Bull growth and margin assumptions)
   - Terminal growth rate (default: 2.5-3.0%)
   - Specific WACC inputs if not using CAPM

## Excel Model Structure

### Sheet Architecture

Create **two sheets**:

1. **DCF** - Main valuation model with sensitivity analysis at bottom
2. **WACC** - Cost of capital calculation

**CRITICAL**: Sensitivity tables go at the BOTTOM of the DCF sheet (not on a separate sheet). This keeps all valuation outputs together.

### Formula Recalculation (MANDATORY)

After creating or modifying the Excel model, **recalculate all formulas** using the recalc.py script from the xlsx skill:

```bash
python recalc.py [path_to_excel_file] [timeout_seconds]
```

Example:
```bash
python recalc.py AAPL_DCF_Model_2025-10-12.xlsx 30
```

The script will:
- Recalculate all formulas in all sheets using LibreOffice
- Scan ALL cells for Excel errors (#REF!, #DIV/0!, #VALUE!, #NAME?, #NULL!, #NUM!, #N/A)
- Return detailed JSON with error locations and counts

**Expected output format:**
```json
{
  "status": "success",           // or "errors_found"
  "total_errors": 0,              // Total error count
  "total_formulas": 42,           // Number of formulas in file
  "error_summary": {}             // Only present if errors found
}
```

**If errors are found**, the output will include details:
```json
{
  "status": "errors_found",
  "total_errors": 2,
  "total_formulas": 42,
  "error_summary": {
    "#REF!": {
      "count": 2,
      "locations": ["DCF!B25", "DCF!C25"]
    }
  }
}
```

**Fix all errors** and re-run recalc.py until status is "success" before delivering the model.

### Formatting Standards

**IMPORTANT**: Follow the xlsx skill for formula construction rules and number formatting conventions. The DCF skill adds specific visual presentation standards.

**Color Scheme - Two Layers**:

**Layer 1: Font Colors (MANDATORY from xlsx skill)**
- **Blue text (RGB: 0,0,255)**: ALL hardcoded inputs (stock price, shares, historical data, assumptions)
- **Black text (RGB: 0,0,0)**: ALL formulas and calculations
- **Green text (RGB: 0,128,0)**: Links to other sheets (WACC sheet references)

**Layer 2: Fill Colors — Professional Blue/Grey Palette (Default unless user specifies otherwise)**
- **Keep it minimal** — use only blues and greys for fills. Do NOT introduce greens, yellows, oranges, or multiple accent colors. A model with too many colors looks amateurish.
- **Default fill palette:**
  - **Section headers**: Dark blue (RGB: 31,78,121 / `#1F4E79`) background with white bold text
  - **Sub-headers/column headers**: Light blue (RGB: 217,225,242 / `#D9E1F2`) background with black bold text
  - **Input cells**: Light grey (RGB: 242,242,242 / `#F2F2F2`) background with blue font — or just white with blue font if you want maximum minimalism
  - **Calculated cells**: White background with black font
  - **Output/summary rows** (per-share value, EV, etc.): Medium blue (RGB: 189,215,238 / `#BDD7EE`) background with black bold font
- **That's it — 3 blues + 1 grey + white.** Resist the urge to add more.
- User-provided templates or explicit color preferences ALWAYS override these defaults.

**How the layers work together:**
- Input cell: Blue font + light grey fill = "Hardcoded input"
- Formula cell: Black font + white background = "Calculated value"
- Sheet link: Green font + white background = "Reference from another sheet"
- Key output: Black bold font + medium blue fill = "This is the answer"

**Font color tells you WHAT it is (input/formula/link). Fill color tells you WHERE you are (header/data/output).**

### Border Standards (REQUIRED for Professional Appearance)

**Thick borders** (1.5pt) around major sections:
- KEY INPUTS section
- PROJECTION ASSUMPTIONS section
- 5-YEAR CASH FLOW PROJECTION section
- TERMINAL VALUE section
- VALUATION SUMMARY section
- Each SENSITIVITY ANALYSIS table

**Medium borders** (1pt) between sub-sections:
- Company Details vs Historical Performance
- Growth Assumptions vs EBIT Margin vs FCF Parameters

**Thin borders** (0.5pt) around data tables:
- Scenario assumption tables (Bear | Base | Bull | Selected)
- Historical vs projected financials matrix

**No borders:** Individual cells within tables (keep clean, scannable)

**Borders are mandatory** - models without professional borders are not client-ready.

**Number Formats** (follows xlsx skill standards):
- **Years**: Format as text strings (e.g., "2024" not "2,024")
- **Percentages**: `0.0%` (one decimal place)
- **Currency**: `$#,##0` for millions; `$#,##0.00` for per-share - ALWAYS specify units in headers ("Revenue ($mm)")
- **Zeros**: Use number formatting to make all zeros "-" (e.g., `$#,##0;($#,##0);-`)
- **Large numbers**: `#,##0` with thousands separator
- **Negative numbers**: `(#,##0)` in parentheses (NOT minus sign)

**Cell Comments (MANDATORY for all hardcoded inputs)**:

Per the xlsx skill, ALL hardcoded values must have cell comments documenting the source. Format: "Source: [System/Document], [Date], [Reference], [URL if applicable]"

**CRITICAL**: Add comments AS CELLS ARE CREATED. Do not defer to the end.

### DCF Sheet Detailed Structure

**Section 1: Header**
```csv
Row,Content
1,[Company Name] DCF Model
2,Ticker: [XXX] | Date: [Date] | Year End: [FYE]
3,Blank
4,Case Selector Cell (1=Bear 2=Base 3=Bull)
5,Case Name Display (formula: =IF([Selector]=1"Bear"IF([Selector]=2"Base""Bull")))
```

**Section 2: Market Data (NOT case dependent)**
```csv
Item,Value
Current Stock Price,$XX.XX
Shares Outstanding (M),XX.X
Market Cap ($M),[Formula]
Net Debt ($M),XXX [or Net Cash if negative]
```

**Section 3: DCF Scenario Assumptions**

Create separate assumption blocks for each scenario (Bear, Base, Bull) with DCF-specific assumptions (Revenue Growth %, EBIT Margin %, Tax Rate %, D&A % of Revenue, CapEx % of Revenue, NWC Change % of ΔRev, Terminal Growth Rate, WACC) laid out horizontally across projection years. Each block must include section header, column header row showing the projection years (FY1, FY2, etc.), and data rows. See `<correct_patterns>` section "Correct Assumption Table Structure" for the exact layout.

**Section 4: Historical & Projected Financials**

**Reference a consolidation column (e.g., "Selected Case") that pulls from scenario blocks**, not scattered IF formulas in every projection row.

```csv
Income Statement ($M),2020A,2021A,2022A,2023A,2024E,2025E,2026E
Revenue,XXX,XXX,XXX,XXX,[=E29*(1+$E$10)],[=F29*(1+$E$11)],[=G29*(1+$E$12)]
  % growth,XX%,XX%,XX%,XX%,[=E29/D29-1],[=F29/E29-1],[=G29/F29-1]
,,,,,,
Gross Profit,XXX,XXX,XXX,XXX,[=E29*E33],[=F29*F33],[=G29*G33]
  % margin,XX%,XX%,XX%,XX%,[=E33/E29],[=F33/F29],[=G33/G29]
,,,,,,
Operating Expenses:,,,,,,,
  S&M,XXX,XXX,XXX,XXX,[=E29*0.15],[=F29*0.14],[=G29*0.13]
  R&D,XXX,XXX,XXX,XXX,[=E29*0.12],[=F29*0.11],[=G29*0.10]
  G&A,XXX,XXX,XXX,XXX,[=E29*0.08],[=F29*0.07],[=G29*0.07]
  Total OpEx,XXX,XXX,XXX,XXX,[=E36+E37+E38],[=F36+F37+F38],[=G36+G37+G38]
,,,,,,
EBIT,XXX,XXX,XXX,XXX,[=E33-E39],[=F33-F39],[=G33-G39]
  % margin,XX%,XX%,XX%,XX%,[=E41/E29],[=F41/F29],[=G41/G29]
,,,,,,
Taxes,(XX),(XX),(XX),(XX),[=E41*$E$24],[=F41*$E$24],[=G41*$E$24]
  Tax rate,XX%,XX%,XX%,XX%,[=E43/E41],[=F43/F41],[=G43/G41]
,,,,,,
NOPAT,XXX,XXX,XXX,XXX,[=E41-E43],[=F41-F43],[=G41-G43]
```

**Key Formula Pattern**:
- Revenue growth: `=E29*(1+$E$10)` where $E$10 is consolidation column for Year 1 growth
- NOT: `=E29*(1+IF($B$6=1,$B$10,IF($B$6=2,$C$10,$D$10)))`

This approach is cleaner, easier to audit, and prevents formula errors by centralizing the scenario logic.

**Section 5: Free Cash Flow Build**

**CRITICAL**: Verify row references point to the CORRECT assumption rows. Test formulas immediately after creation.

```csv
Cash Flow ($M),2020A,2021A,2022A,2023A,2024E,2025E,2026E
NOPAT,XXX,XXX,XXX,XXX,[=E45],[=F45],[=G45]
(+) D&A,XXX,XXX,XXX,XXX,[=E29*$E$21],[=F29*$E$21],[=G29*$E$21]
    % of Rev,XX%,XX%,XX%,XX%,[=E58/E29],[=F58/F29],[=G58/G29]
(-) CapEx,(XX),(XX),(XX),(XX),[=E29*$E$22],[=F29*$E$22],[=G29*$E$22]
    % of Rev,XX%,XX%,XX%,XX%,[=E60/E29],[=F60/F29],[=G60/G29]
(-) Δ NWC,(XX),(XX),(XX),(XX),[=(E29-D29)*$E$23],[=(F29-E29)*$E$23],[=(G29-F29)*$E$23]
    % of Δ Rev,XX%,XX%,XX%,XX%,[=E62/(E29-D29)],[=F62/(F29-E29)],[=G62/(G29-F29)]
,,,,,,
Unlevered FCF,XXX,XXX,XXX,XXX,[=E57+E58-E60-E62],[=F57+F58-F60-F62],[=G57+G58-G60-G62]
```

**Row reference examples** (based on layout planning):
- $E$21 = D&A % assumption (consolidation column, row 21)
- $E$22 = CapEx % assumption (consolidation column, row 22)
- $E$23 = NWC % assumption (consolidation column, row 23)
- E29 = Revenue for year (row 29)
- E45 = NOPAT for year (row 45)

**Before writing formulas**: Confirm these row numbers match the actual layout. Test one column, then copy across.

**Section 6: Discounting & Valuation**
```csv
DCF Valuation,2024E,2025E,2026E,2027E,2028E,Terminal
Unlevered FCF ($M),XXX,XXX,XXX,XXX,XXX,
Period,0.5,1.5,2.5,3.5,4.5,
Discount Factor,0.XX,0.XX,0.XX,0.XX,0.XX,
PV of FCF ($M),XXX,XXX,XXX,XXX,XXX,
,,,,,,
Terminal FCF ($M),,,,,,,XXX
Terminal Value ($M),,,,,,,XXX
PV Terminal Value ($M),,,,,,,XXX
,,,,,,
Valuation Summary ($M),,,,,,
Sum of PV FCFs,XXX,,,,,
PV Terminal Value,XXX,,,,,
Enterprise Value,XXX,,,,,
(-) Net Debt,(XX),,,,,
Equity Value,XXX,,,,,
,,,,,,
Shares Outstanding (M),XX.X,,,,,
IMPLIED PRICE PER SHARE,$XX.XX,,,,,
Current Stock Price,$XX.XX,,,,,
Implied Upside/(Downside),XX%,,,,,
```

### WACC Sheet Structure

```csv
COST OF EQUITY CALCULATION,,
Risk-Free Rate (10Y Treasury),X.XX%,[Yellow input]
Beta (5Y monthly),X.XX,[Yellow input]
Equity Risk Premium,X.XX%,[Yellow input]
Cost of Equity,X.XX%,[Calculated blue]
,,
COST OF DEBT CALCULATION,,
Credit Rating,AA-,[Yellow input]
Pre-Tax Cost of Debt,X.XX%,[Yellow input]
Tax Rate,XX.X%,[Link to DCF sheet]
After-Tax Cost of Debt,X.XX%,[Calculated blue]
,,
CAPITAL STRUCTURE,,
Current Stock Price,$XX.XX,[Link to DCF]
Shares Outstanding (M),XX.X,[Link to DCF]
Market Capitalization ($M),"X,XXX",[Calculated]
,,
Total Debt ($M),XXX,[Yellow input]
Cash & Equivalents ($M),XXX,[Yellow input]
Net Debt ($M),XXX,[Calculated]
,,
Enterprise Value ($M),"X,XXX",[Calculated]
,,
WACC CALCULATION,Weight,Cost,Contribution
Equity,XX.X%,X.X%,X.XX%
Debt,XX.X%,X.X%,X.XX%
,,
WEIGHTED AVERAGE COST OF CAPITAL,X.XX%,[Green output]
```

**Key WACC Formulas:**
```
Market Cap = Price × Shares
Net Debt = Total Debt - Cash
Enterprise Value = Market Cap + Net Debt
Equity Weight = Market Cap / EV
Debt Weight = Net Debt / EV
WACC = (Cost of Equity × Equity Weight) + (After-tax Cost of Debt × Debt Weight)
```

### Sensitivity Analysis (Bottom of DCF Sheet)

**TERMINOLOGY REMINDER**: "Sensitivity tables" = simple 2D grids with row headers, column headers, and formulas in each data cell. NOT Excel's "Data Table" feature (Data → What-If Analysis → Data Table). You will use openpyxl to write regular Excel formulas into each cell.

**Location**: Rows 87+ on DCF sheet (NOT a separate sheet)

**Three sensitivity tables, vertically stacked:**

1. **WACC vs Terminal Growth** (rows 87-100) - 5x5 grid = 25 cells with formulas
2. **Revenue Growth vs EBIT Margin** (rows 102-115) - 5x5 grid = 25 cells with formulas
3. **Beta vs Risk-Free Rate** (rows 117-130) - 5x5 grid = 25 cells with formulas

**Total formulas to write: 75** (this is required, not optional)

**CRITICAL**: All sensitivity table cells must be populated programmatically with formulas using openpyxl. DO NOT use linear approximation shortcuts. DO NOT leave placeholder text or notes about manual steps. DO NOT rationalize leaving cells empty because "it's complex" - use a Python loop to generate the formulas.

**Table Setup:**
1. Create table structure with row/column headers (the assumption values to test)
2. Populate EVERY data cell with a formula that:
   - Uses the row header value (e.g., WACC = 9.0%)
   - Uses the column header value (e.g., Terminal Growth = 3.0%)
   - Recalculates the full DCF with those specific assumptions
   - Returns the implied share price for that scenario
3. All cells must contain working formulas when delivered
4. Format cells with conditional formatting: Green scale for higher values, red scale for lower values
5. Bold the base case cell
6. Leave 1-2 blank rows between tables

**No manual intervention required** - the sensitivity tables must be fully functional when the user opens the file.

## Case Selector Implementation

**Three-Case Framework:**

### Bear Case
- Conservative revenue growth (low end of historical range)
- Margin compression or no expansion
- Higher WACC (risk premium increase)
- Lower terminal growth rate
- Higher CapEx assumptions

### Base Case
- Consensus or management guidance revenue growth
- Moderate margin expansion based on operating leverage
- Current market-implied WACC
- GDP-aligned terminal growth (2.5-3.0%)
- Standard CapEx assumptions

### Bull Case
- Optimistic revenue growth (high end of projections)
- Significant margin expansion
- Lower WACC (reduced risk premium)
- Higher terminal growth (3.5-5.0%)
- Reduced CapEx intensity

**Formula Implementation:**

**DO NOT use nested IF formulas scattered throughout.** Instead, create a consolidation column that uses INDEX or OFFSET formulas to pull from the appropriate scenario block.

**Recommended pattern (using INDEX):**
`=INDEX(B10:D10, 1, $B$6)` where `B10:D10` = Bear/Base/Bull values, `1` = row offset, `$B$6` = case selector cell (1, 2, or 3)

**Then reference the consolidation column** in all projections:
`Revenue Year 1: =D29*(1+$E$10)` where $E$10 is the consolidation column value for Year 1 growth.

This approach centralizes scenario logic, making the model easier to audit and maintain.

## Deliverables Structure

**File naming**: `[Ticker]_DCF_Model_[Date].xlsx`

**Two sheets**:
1. **DCF** - Complete model with Bear/Base/Bull cases + three sensitivity tables at bottom (WACC vs Terminal Growth, Revenue Growth vs EBIT Margin, Beta vs Risk-Free Rate)
2. **WACC** - Cost of capital calculation

**Key features**: Case selector (1/2/3), consolidation column with INDEX/OFFSET formulas, color-coded cells, cell comments on all inputs, professional borders

## Best Practices

### Model Construction
1. **Build incrementally**: Complete each section before moving to next
2. **Test as building**: Enter sample numbers to verify formulas
3. **Use consistent structure**: Similar calculations follow similar patterns
4. **Comment complex formulas**: Add notes for unusual calculations
5. **Build in checks**: Sum checks and balance checks where applicable

### Documentation
1. **Document all assumptions**: Explain reasoning behind key inputs
2. **Cite data sources**: Note where each data point came from
3. **Explain methodology**: Describe any non-standard approaches
4. **Flag uncertainties**: Highlight areas with limited visibility

### Quality Control
1. **Cross-check calculations**: Verify math in multiple ways
2. **Stress test assumptions**: Run sensitivity to ensure model is robust
3. **Peer review**: Have someone else check formulas
4. **Version control**: Save versions as work progresses

## Common Variations

### High-Growth Technology Companies
- Longer projection period (7-10 years)
- Higher initial growth rates (20-30%)
- Significant margin expansion over time
- Higher WACC (12-15%)
- Model unit economics (users, ARPU, etc.)

### Mature/Stable Companies
- Shorter projection period (3-5 years)
- Modest growth rates (GDP +1-3%)
- Stable margins
- Lower WACC (7-9%)
- Focus on cash generation and capital allocation

### Cyclical Companies
- Model through economic cycle
- Normalize margins at mid-cycle
- Consider trough and peak scenarios
- Adjust beta for cyclicality

### Multi-Segment Companies
- Separate DCFs for each business unit
- Different growth rates and margins by segment
- Sum-of-parts valuation
- Consider synergies

## Troubleshooting

**If you encounter errors or unreasonable results, read [TROUBLESHOOTING.md](./TROUBLESHOOTING.md) for detailed debugging guidance.**

## Workflow Integration

### At Start of DCF Build

1. **Gather market data**:
   - Check for available MCP servers for current market data
   - Use web search/fetch for stock prices, beta, and other market metrics
   - Request from user if specific data is needed

2. **Gather historical financials**:
   - Check for available MCP servers (Daloopa, etc.)
   - Request from user if not available via MCP
   - Manual extraction from 10-Ks if necessary

3. **Begin model construction** using the DCF methodology detailed in this skill

### During Model Construction

1. **Build Excel model** using openpyxl with formulas (not hardcoded values)
2. **Follow xlsx skill conventions** for formula construction and formatting
3. **Apply fill colors only if requested** by user or if specific brand guidelines are provided

### Before Delivering Model (MANDATORY)

1. **Verify structure**:
   - Scenario blocks for Bear/Base/Bull with assumptions across projection years
   - Case selector functional with formulas referencing correct scenario blocks
   - Sensitivity tables at bottom of DCF sheet (not separate sheet)
   - Font colors: Blue inputs, black formulas, green sheet links
   - Cell comments on ALL hardcoded inputs
   - Professional borders around major sections

2. **Recalculate formulas**: Run `python recalc.py model.xlsx 30`

3. **Check output**:
   - If `status` is `"success"` → Continue to step 4
   - If `status` is `"errors_found"` → Check `error_summary` and read [TROUBLESHOOTING.md](./TROUBLESHOOTING.md) for debugging guidance

4. **Fix errors and re-run recalc.py** until status is "success"

5. **Spot-check formulas**:
   - Test one FCF formula - does it reference the correct assumption rows?
   - Change case selector - does the consolidation column update properly?
   - Verify revenue formulas reference consolidation column (not nested IF formulas)

6. **Deliver model**

### Available Data Sources

- **MCP servers**: If configured (Daloopa for historical financials)
- **Web search/fetch**: For current stock prices, beta, and market data
- **User-provided data**: Historical financials, consensus estimates
- **Manual extraction**: SEC EDGAR filings as fallback

## Final Output Checklist

Before delivering DCF model:

**Required:**
- Run `python recalc.py model.xlsx 30` until status is "success" (zero formula errors)
- Two sheets: DCF (with sensitivity at bottom), WACC
- Font colors: Blue=inputs, Black=formulas, Green=sheet links
- Cell comments on ALL hardcoded inputs
- Sensitivity tables fully populated with formulas
- Professional borders around major sections

**Validation:**
- OpEx based on revenue (not gross profit)
- Terminal value 50-70% of EV
- Terminal growth < WACC
- Tax rate 21-28%
- File naming: `[Ticker]_DCF_Model_[Date].xlsx`