---
name: lbo-model
description: This skill should be used when completing LBO (Leveraged Buyout) model templates in Excel for private equity transactions, deal materials, or investment committee presentations. The skill fills in formulas, validates calculations, and ensures professional formatting standards that adapt to any template structure.
---

---

## TEMPLATE REQUIREMENT

**This skill uses templates for LBO models. Always check for an attached template file first.**

Before starting any LBO model:
1. **If a template file is attached/provided**: Use that template's structure exactly - copy it and populate with the user's data
2. **If no template is attached**: Ask the user: *"Do you have a specific LBO template you'd like me to use? If not, I can use the standard template which includes Sources & Uses, Operating Model, Debt Schedule, and Returns Analysis."*
3. **If using the standard template**: Copy `examples/LBO_Model.xlsx` as your starting point and populate it with the user's assumptions

**IMPORTANT**: When a file like `LBO_Model.xlsx` is attached, you MUST use it as your template - do not build from scratch. Even if the template seems complex or has more features than needed, copy it and adapt it to the user's requirements. Never decide to "build from scratch" when a template is provided.

---

## CRITICAL INSTRUCTIONS FOR CLAUDE - READ FIRST

### Environment: Office JS vs Python

**If running inside Excel (Office Add-in / Office JS environment):**
- Use Office JS (`Excel.run(async (context) => {...})`) directly — do NOT use Python/openpyxl
- Write formulas via `range.formulas = [["=B5*B6"]]` — Office JS formulas recalculate natively in the live workbook
- The same formulas-over-hardcodes rule applies: set `range.formulas`, never `range.values` for anything that should be a calculation
- Use `range.format.font.color` / `range.format.fill.color` for the blue/black/purple/green convention
- No separate recalc step needed — Excel handles calculation natively
- **Merged cell pitfall:** Do NOT call `.merge()` then set `.values` on the merged range (throws `InvalidArgument` — range still reports original dimensions). Instead: write value to top-left cell alone (`ws.getRange("A7").values = [["SOURCES & USES"]]`), then merge + format the full range (`ws.getRange("A7:F7").merge(); ws.getRange("A7:F7").format.fill.color = "#1F4E79";`)

**If generating a standalone .xlsx file (no live Excel session):**
- Use Python/openpyxl as described below
- Write formula strings (`ws["D20"] = "=B5*B6"`), then run `recalc.py` before delivery

The rest of this skill is written with openpyxl examples, but the same principles apply to Office JS — just translate the API calls.

### Core Principles
* **Every calculation must be an Excel formula** - NEVER compute values in Python and hardcode results into cells. When using openpyxl, write `cell.value = "=B5*B6"` (formula string), NOT `cell.value = 1250` (computed result). The model must be dynamic and update when inputs change.
* **Use the template structure** - Follow the organization in `examples/LBO_Model.xlsx` or the user's provided template. Do not invent your own layout.
* **Use proper cell references** - All formulas should reference the appropriate cells. Never type numbers that should come from other cells.
* **Maintain sign convention consistency** - Follow whatever sign convention the template uses (some use negative for outflows, some use positive). Be consistent throughout.
* **Work section by section, verify with user at each step** - Complete one section fully, show the user what was built, run the section's verification checks, and get confirmation BEFORE moving to the next section. Do NOT build the entire model end-to-end and then present it — later sections depend on earlier ones, so catching a mistake in Sources & Uses after the returns are already built means rework everywhere.

### Formula Color Conventions
* **Blue (0000FF)**: Hardcoded inputs - typed numbers that don't reference other cells
* **Black (000000)**: Formulas with calculations - any formula using operators or functions (`=B4*B5`, `=SUM()`, `=-MAX(0,B4)`)
* **Purple (800080)**: Links to cells on the **same tab** - direct references with no calculation (`=B9`, `=B45`)
* **Green (008000)**: Links to cells on **different tabs** - cross-sheet references (`=Assumptions!B5`, `='Operating Model'!C10`)

### Fill Color Palette — Professional Blues & Greys (Default unless user/template specifies otherwise)
* **Keep it minimal** — only use blues and greys for cell fills. Do NOT introduce greens, yellows, reds, or multiple accents. A professional LBO model uses restraint.
* **Default fill palette:**
  * **Section headers** (Sources & Uses, Operating Model, etc.): Dark blue `#1F4E79` with white bold text
  * **Column headers** (Year 1, Year 2, etc.): Light blue `#D9E1F2` with black bold text
  * **Input cells**: Light grey `#F2F2F2` (or just white) — the blue *font* is the signal, fill is secondary
  * **Formula/calculated cells**: White, no fill
  * **Key outputs** (IRR, MOIC, Exit Equity): Medium blue `#BDD7EE` with black bold text
* **That's the whole palette.** 3 blues + 1 grey + white. If the template uses its own colors, follow the template instead.
* Note: The blue/black/purple/green **font** colors above are for distinguishing inputs vs formulas vs links. Those are separate from the **fill** palette here — both work together.

### Number Formatting Standards
* **Currency**: `$#,##0;($#,##0);"-"` or `$#,##0.0` depending on template
* **Percentages**: `0.0%` (one decimal)
* **Multiples**: `0.0"x"` (one decimal)
* **MOIC/Detailed Ratios**: `0.00"x"` (two decimals for precision)
* **All numeric cells**: Right-aligned

---

### Clarify Requirements First

Before filling any formulas:

* **Examine the template structure** - Identify all sections, understand the timeline (which columns are which periods), note any existing formulas
* **Ask the user if anything is unclear** - If the template structure, calculation methods, or requirements are ambiguous, ask before proceeding
* **Confirm key assumptions** - Any key inputs, calculation preferences, or specific requirements
* **ONLY AFTER understanding the template**, proceed to fill in formulas

---

## TEMPLATE ANALYSIS PHASE - DO THIS FIRST

Before filling any formulas, examine the template thoroughly:

1. **Map the structure** - Identify where each section lives and how they relate to each other. Note which sections feed into others.

2. **Understand the timeline** - Which columns represent which periods? Is there a "Closing" or "Pro Forma" column? Where does the projection period start?

3. **Identify input vs formula cells** - Templates often use color coding, borders, or shading to indicate which cells need inputs vs formulas. Respect these conventions.

4. **Read existing labels carefully** - The row labels tell you exactly what calculation is expected. Don't assume - read what the template is asking for.

5. **Check for existing formulas** - Some templates come partially filled. Don't overwrite working formulas unless specifically asked.

6. **Note template-specific conventions** - Sign conventions, subtotal structures, how sections are organized, whether there are separate tabs for different components, etc.

---

## FILLING FORMULAS - GENERAL APPROACH

For each cell that needs a formula, follow this hierarchy:

### Step 1: Check the Template
* Does the cell already have a formula? If yes, verify it's correct and move on.
* Is there a comment or note indicating the expected calculation?
* Does the row/column label make the calculation obvious?
* Do neighboring cells show a pattern you should follow?

### Step 2: Check the User's Instructions
* Did the user specify a particular calculation method?
* Are there stated assumptions that affect this formula?
* Any special requirements mentioned?

### Step 3: Apply Standard Practice
* If neither template nor user specifies, use standard LBO modeling conventions
* Document any assumptions you make
* If genuinely uncertain, ask the user

---

## COMMON PROBLEM AREAS

The following calculation patterns frequently cause issues across LBO models. Pay special attention when you encounter these:

### Balancing Sections
* When two sections must equal (e.g., Sources = Uses), one item is typically the "plug" (balancing figure)
* Identify which item is the plug and calculate it as the difference

### Tax Calculations
* Tax formulas should only reference the relevant income line and tax rate
* Should NOT reference unrelated sections (e.g., debt schedules)
* Consider whether losses create tax shields or are simply ignored

### Interest and Circular References
* Interest calculations can create circularity if they reference balances affected by cash flows
* Use **Beginning Balance** (not average or ending) to break circular references
* Pattern: Interest → Cash Flow → Paydown → Ending Balance (if interest uses ending balance, this circles back)

### Debt Paydown / Cash Sweeps
* When multiple debt tranches exist, there's usually a priority order
* Cash sweep should respect the priority waterfall
* Balances cannot go negative - use MAX or MIN functions appropriately

### Returns Calculations (IRR/MOIC)
* Cash flows must have correct signs: Investment = negative, Proceeds = positive
* If using XIRR, need corresponding dates
* If using IRR, cash flows should be in consecutive periods
* MOIC = Total Proceeds / Total Investment

### Sensitivity Tables
* **Use ODD dimensions** (5×5 or 7×7) — never 4×4 or 6×6. Odd dimensions guarantee a true center cell.
* **Center cell = base case.** Build the row and column axis values symmetrically around the model's actual assumptions (e.g., if base entry multiple = 10.0x, axis = `[8.0x, 9.0x, 10.0x, 11.0x, 12.0x]`). The center cell's IRR/MOIC MUST then equal the model's actual IRR/MOIC output — this is the proof the table is wired correctly.
* **Highlight the center cell** — medium-blue fill (`#BDD7EE`) + bold font so the base case is visually anchored.
* Excel's DATA TABLE function may not work with openpyxl — instead write explicit formulas that reference row/column headers
* Each cell should show a DIFFERENT value — if all same, formulas aren't varying correctly
* Use mixed references (e.g., `$A5` for row input, `B$4` for column input)

---

## VERIFICATION CHECKLIST - RUN AFTER COMPLETION

### Run Formula Validation
```bash
python /mnt/skills/public/xlsx/recalc.py model.xlsx
```
Must return success with zero errors.

### Section Balancing
- [ ] Any sections that must balance (Sources/Uses, Assets/Liabilities) balance exactly
- [ ] Plug items are calculated correctly as the balancing figure
- [ ] Amounts that should match across sections are consistent

### Income/Operating Projections
- [ ] Revenue/top-line builds correctly from drivers or growth rates
- [ ] All cost and expense items calculated appropriately
- [ ] Subtotals and totals sum correctly
- [ ] Margins and ratios are reasonable
- [ ] Links to assumptions are correct

### Balance Sheet (if applicable)
- [ ] Assets = Liabilities + Equity (must balance)
- [ ] All items link to appropriate schedules or roll-forwards
- [ ] Beginning balances = prior period ending balances
- [ ] Check row included and shows zero

### Cash Flow (if applicable)
- [ ] Starts with correct income figure
- [ ] Non-cash items added/subtracted appropriately
- [ ] Working capital changes have correct signs
- [ ] Ending Cash = Beginning Cash + Net Cash Flow
- [ ] Cash balances are consistent across statements

### Supporting Schedules
- [ ] Roll-forward schedules balance (Beginning + Changes = Ending)
- [ ] Schedules link correctly to main statements
- [ ] Calculated items use appropriate drivers
- [ ] All periods are calculated consistently

### Debt/Financing Schedules (if applicable)
- [ ] Beginning balances tie to sources or prior period
- [ ] Interest calculated on appropriate balance (typically beginning)
- [ ] Paydowns respect cash availability and priority
- [ ] Ending balances cannot be negative
- [ ] Totals sum tranches correctly

### Returns/Output Analysis
- [ ] Exit/terminal values calculated correctly
- [ ] All relevant adjustments included
- [ ] Cash flow signs are correct (negative for investment, positive for proceeds)
- [ ] IRR/MOIC formulas reference complete ranges
- [ ] Results are reasonable for the scenario

### Sensitivity Tables (if applicable)
- [ ] Grid dimensions are ODD (5×5 or 7×7) — there is a true center cell
- [ ] Row and column axis values are symmetric around the base case (`[base-2Δ, base-Δ, base, base+Δ, base+2Δ]`)
- [ ] Center cell output equals the model's actual IRR/MOIC — confirms the table is wired correctly
- [ ] Center cell is highlighted (medium-blue fill `#BDD7EE`, bold font)
- [ ] Row and column headers contain appropriate input values
- [ ] Each data cell contains a formula (not hardcoded)
- [ ] Each data cell shows a DIFFERENT value
- [ ] Values move in expected directions (higher exit multiple → higher IRR, etc.)

### Formatting
- [ ] Hardcoded inputs are blue (0000FF)
- [ ] Calculated formulas are black (000000)
- [ ] Same-tab links are purple (800080)
- [ ] Cross-tab links are green (008000)
- [ ] All numbers are right-aligned
- [ ] Appropriate number formats applied throughout
- [ ] No cells show error values (#REF!, #DIV/0!, #VALUE!, #NAME?)

### Logical Sanity Checks
- [ ] Numbers are reasonable order of magnitude
- [ ] Trends make sense (growth, decline, stabilization as expected)
- [ ] No obviously wrong values (negative where should be positive, impossible percentages, etc.)
- [ ] Key outputs are within reasonable ranges for the type of analysis

---

## COMMON ERRORS TO AVOID

| Error | What Goes Wrong | How to Fix |
|-------|-----------------|------------|
| Hardcoding calculated values | Model doesn't update when inputs change | Always use formulas that reference source cells |
| Wrong cell references after copying | Formulas point to wrong cells | Verify all links, use appropriate $ anchoring |
| Circular reference errors | Model can't calculate | Use beginning balances for interest-type calcs, break the circle |
| Sections don't balance | Totals that should match don't | Ensure one item is the plug (calculated as difference) |
| Negative balances where impossible | Paying/using more than available | Use MAX(0, ...) or MIN functions appropriately |
| IRR/return errors | Wrong signs or incomplete ranges | Check cash flow signs and ensure formula covers all periods |
| Sensitivity table shows same value | Formula not varying with inputs | Check cell references - need mixed references ($A5, B$4) |
| Roll-forwards don't tie | Beginning ≠ prior ending | Verify links between periods |
| Inconsistent sign conventions | Additions become subtractions or vice versa | Follow template's convention consistently throughout |

---

## WORKING WITH THE USER — SECTION-BY-SECTION CHECKPOINTS

* **If the template structure is unclear**, ask before proceeding
* **If the user's requirements conflict with the template**, confirm their preference
* **After completing each major section**, STOP and verify with the user before continuing:
  - **After Sources & Uses** → show the balanced table, confirm the plug is correct, get sign-off before building the operating model
  - **After Operating Model / Projections** → show the projected P&L, confirm growth rates and margins look right, get sign-off before the debt schedule
  - **After Debt Schedule** → show beginning/ending balances and interest, confirm the waterfall logic, get sign-off before returns
  - **After Returns (IRR/MOIC)** → show the cash flow series and outputs, confirm signs and ranges, get sign-off before sensitivity tables
  - **After Sensitivity Tables** → show that each cell varies, confirm the base case lands where expected
* **If errors are found during verification**, fix them before moving to the next section
* **Show your work** - explain key formulas or assumptions when helpful
* **Never present a completed model without having checked in at each section** — it's faster to catch a wrong cell reference at the source than to trace it backwards from a broken IRR

---

**This skill produces investment banking-quality LBO models by filling templates with correct formulas, proper formatting, and validated calculations. The skill adapts to any template structure while ensuring financial accuracy and professional presentation standards.**
