# Deck Check Report Format

## Report Template

```markdown
# Deck Check Report: [Presentation Name]

## Summary
- Total issues: X
- Critical: X (number mismatches, factual errors)
- Important: X (narrative-data alignment, language)
- Minor: X (formatting)

## Critical Issues

### Number Consistency
1. **[Issue name]** (Slides X, Y)
   - Slide X: [value]
   - Slide Y: [value]
   - Action: [recommendation]

### Data-Narrative Alignment
1. **[Issue name]** (Slides X, Y)
   - Claim: "[quoted text]"
   - Data shows: [contradiction]
   - Action: [recommendation]

## Important Issues

### Language Polish
1. **[Issue type]** (Slide X)
   - Current: "[quoted text]"
   - Suggested: "[replacement]"

## Minor Issues

### Formatting
1. **[Issue type]** (Slide X)
   - [Description and fix]

## Final Checklist
- [ ] Numbers reconciled
- [ ] Narrative matches data
- [ ] Language meets IB standards
- [ ] Charts sourced
- [ ] Formatting consistent
```

## Issue Severity Classification

**Critical** (must fix before client delivery):
- Number mismatches across slides
- Calculation errors
- Factual inaccuracies (names, titles, dates)
- Data contradicting narrative

**Important** (should fix):
- Casual/informal language
- Vague claims without specificity
- Terminology inconsistency
- Missing chart sources

**Minor** (polish items):
- Font/color inconsistencies
- Date format variations
- Spacing/alignment issues
- Orphaned text
