---
name: ic-memo
description: Draft a structured investment committee memo for PE deal approval. Synthesizes due diligence findings, financial analysis, and deal terms into a professional IC-ready document. Use when preparing for investment committee, writing up a deal, or creating a formal recommendation. Triggers on "write IC memo", "investment committee memo", "deal write-up", "prepare IC materials", or "recommendation memo".
---

# Investment Committee Memo

## Workflow

### Step 1: Gather Inputs

Collect from the user (or from prior analysis in the session):

- Company overview and business description
- Industry/market context
- Historical financials (3-5 years)
- Management assessment
- Deal terms (price, structure, financing)
- Due diligence findings (commercial, financial, legal, operational)
- Value creation plan / 100-day plan
- Returns analysis (base, upside, downside)

### Step 2: Draft Memo Structure

Standard IC memo format:

**I. Executive Summary** (1 page)
- Company description, deal rationale, key terms
- Recommendation and headline returns
- Top 3 risks and mitigants

**II. Company Overview** (1-2 pages)
- Business description, products/services
- Customer base and go-to-market
- Competitive positioning
- Management team

**III. Industry & Market** (1 page)
- Market size and growth
- Competitive landscape
- Secular trends / tailwinds
- Regulatory environment

**IV. Financial Analysis** (2-3 pages)
- Historical performance (revenue, EBITDA, margins, cash flow)
- Quality of earnings adjustments
- Working capital analysis
- Capex requirements

**V. Investment Thesis** (1 page)
- Why this is an attractive investment (3-5 pillars)
- Value creation levers (organic growth, margin expansion, M&A, multiple expansion)
- 100-day priorities

**VI. Deal Terms & Structure** (1 page)
- Enterprise value and implied multiples
- Sources & uses
- Capital structure / leverage
- Key legal terms

**VII. Returns Analysis** (1 page)
- Base, upside, and downside scenarios
- IRR and MOIC across scenarios
- Key assumptions driving returns
- Sensitivity analysis

**VIII. Risk Factors** (1 page)
- Key risks ranked by severity and likelihood
- Mitigants for each risk
- Deal-breaker risks (if any)

**IX. Recommendation**
- Clear recommendation: Proceed / Pass / Conditional proceed
- Key conditions or next steps

### Step 3: Output Format

- Default: Word document (.docx) with professional formatting
- Alternative: Markdown for quick review
- Include tables for financials and returns, not just prose

## Important Notes

- IC memos should be factual and balanced — present both bull and bear cases honestly
- Don't minimize risks. IC members will find them anyway; credibility matters
- Use the firm's standard memo template if the user provides one
- Financial tables should tie — check that EBITDA bridges, S&U balances, and returns math is consistent
- Ask for missing inputs rather than making assumptions on deal terms or returns
